On demand

Agent Skills: Transform Claude from Assistant to Specialized Agent

Learn how to turn Claude from a conversational assistant into a specialized agent that executes complex, repeatable workflows tailored to your specific needs. Join Marius Buleandra from Anthropic's Applied AI team as he shares how Agent Skills can automate tasks that used to take hours—from customer prep work to enterprise document creation—and shows you how to build your own custom skills.

In this technical deep dive, you'll discover the architecture behind Skills, see live demonstrations of both pre-built and custom skills in action, and learn best practices for creating skills that encode your organization's unique workflows and expertise.

Featured speakers

  • Marius Buleandra

    Applied AI Team @ Anthropic and Former YC Founder

What you’ll learn

  • Understand the Skills mental model – Learn how Skills transform Claude from a generalist into a specialist for your specific workflows, with access to your tools and processes

  • See real-world applications – Discover when to use Skills for specialized tasks, repeatable workflows, and complex multi-step processes, with live demos of document creation and custom workflow automation

  • Learn the technical architecture – Understand how Skills work under the hood, from Claude's VM environment to skill loading and execution patterns

  • Build your own custom Skills – Get hands-on guidance for creating Skills using the Skill Creator, API, or Claude Code, with best practices for scope, examples, and composition

  • Automate your repetitive work – Transform tasks that take hours into 3-minute workflows by encoding your organization's expertise into reusable Skills

Transform how your organization operates with Claude

Agent Skills: Transform Claude from assistant to specialized agent | Claude by Anthropic