On demand

AI agents in the Enterprise: Leadership lessons and demos from Box and Anthropic

Join us for a technical deep dive into AI agents with leaders from Anthropic and Box. You’ll get practical leadership lessons on how to build and scale sophisticated AI agents. Learn about the latest innovations with Sonnet 3.7 in action, and how Box is reimagining their roadmap to focus on enterprise AI agents. You'll also see live demonstrations including an exclusive first look at Anthropic’s first agent product in research preview (Claude Code).

Featured speakers

  • Michael Gerstenhaber

    Head of Product Management at Anthropic

  • Barry Zhang

    Member of Technical Staff at Anthropic

  • Ben Kus

    CTO at Box

What you’ll learn

This session will combine practical leadership lessons with hands-on demos to show you how to drive real-world impact with AI agents.

  • The evolution of AI agents and their business impact

  • Real-world implementation strategies and lessons learned

  • How Box is leveraging Claude to power enterprise AI agents across use cases like metadata extraction, search, and more

  • Live demonstration of Claude Code and agent capabilities

  • Best practices for enterprise deployment

Transform how your organization operates with Claude