Oct 8, 2026 — 12:00 – 1:00 PM PT

AI as an Engineering Leadership Multiplier

Most conversations about AI in engineering focus on how the IC role is changing, but the engineering leadership role is adapting too. Today's leaders are expected to absorb more context, make higher-quality decisions, stay hands-on, and create clarity across a growing surface area, all within the same finite time. This session explores practical ways to use AI as a leadership multiplier without outsourcing judgment, accountability, or the human work of leadership.

This session is a part of the Guest Lecture: Leadership in Engineering series. Views expressed are the speakers' own, not Anthropic's.

Featured speakers

  • Sudheer Anne

    Head of Engineering, Capital @ Stripe

What you’ll learn

  • Leverage AI to rapidly synthesize complex technical, organizational, and business context into key decisions, risks, and open questions that require attention.

  • Improve decision quality by using AI as a thought partner to pressure-test decisions, challenge assumptions, and surface alternatives.

  • Identify recurring leadership tasks that can be turned into repeatable AI-assisted workflows that compound over time.

  • Apply AI without giving up the parts of leadership that still require human judgment, accountability, trust, and authentic communication.

Transform how your organization operates with Claude