On demand

Transforming Financial Analysis at scale: How BCI leverages Claude's Financial Analysis solution

Join Anthropic and British Columbia Investment Management Corporation (BCI) for a deep dive into how AI tools like Claude’s Financial Analysis Solution are revolutionizing investment research and financial modeling. See real-world use cases from one of Canada’s leading institutional investors, explore advanced remote terminal capabilities, and discover how MCP integrations create seamless research workflows. This session combines product innovation with proven implementation strategies from the field.

Featured speakers

  • Nicholas Lin

    Head of Product for Financial Services @ Anthropic

  • Ally Mueller

    GTM, Anthropic

  • Ben Letalik

    Senior Director, Digital Transformation & Innovation, BCI

What you’ll learn

  • Real business impact: Examples of BCI's implementation and use of AI in its investment processes

  • Remote terminal mastery: Live demonstrations of generating comprehensive Excel models, presentations, and expanded analytical outputs

  • MCP ecosystem power: Deep dive into financial MCP integrations that transform research workflows

  • Implementation best practices: Proven strategies for deploying advanced financial analysis solutions at scale

Transform how your organization operates with Claude

Transforming financial analysis at scale: How BCI leverages Claude's financial analysis solution | Claude by Anthropic