On demand

Best Practices: Claude for Excel and Claude for PowerPoint

This session is for professionals who are ready to move beyond one-off prompts and make Claude a reliable part of how they actually work — from first draft to final deliverable. We'll focus on the habits, setups, and techniques that turn Claude from a helpful tool into a true workflow accelerator.

Free trial offer. Valid payment method required. Offer expires April 1 and ends 30 days after redemption. After your 30-day free trial, your subscription automatically renews at the then-current Claude Pro price (plus applicable taxes) until you cancel. Cancel anytime in your account settings. Offer subject to the Consumer Terms of Service. If you are in the EU/EEA, you have the right to withdraw from this contract within 14 days of subscribing without giving any reason. By starting your free trial and accessing Claude Pro, you consent to immediate performance of the service and acknowledge that you will lose your right of withdrawal once you have fully accessed the digital content during the withdrawal period.

Featured speakers

  • Dan Mason

    Applied AI @ Anthropic

  • Emily Gray

    GTM @ Anthropic

  • Nicholas Lin

    Head of Product for Financial Services @ Anthropic

  • Lina Moufarreh

    Applied AI @ Anthropic

What you’ll learn

  • How to set your files up for success — so Claude understands your templates, slide masters, and data structures from the start, and generates outputs that fit seamlessly into your existing workflow rather than requiring heavy cleanup.

  • How to prompt with intent — moving from basic requests to techniques that let you target specific slides or cells, chain edits without losing context, and get outputs that actually match your organization's standards and voice.

  • How to work across apps — Claude can now open, edit, and pass context between Excel and PowerPoint, so you can move a chart directly into a presentation without the usual copy-paste friction. We'll show you how to use this capability as part of a end-to-end workflow.

  • How to connect Claude to the tools you already use — with connectors for Google Drive, Gmail, and dozens of other enterprise tools, you can bring live data and context directly into your decks and spreadsheets without switching between apps.

Transform how your organization operates with Claude