Jan 20, 2027 — 3:00 – 4:00 PM GMT

Best Practices for Government: Expanding Claude Across Your Department

You can access Claude through your cloud provider, and now you want to bring it to your teams. Where do you start?

Join us for a practical walkthrough of a clear path from first test to managed rollout of claude code and claude desktop on Amazon Bedrock, Google Cloud’s Agent Platform, or Microsoft Foundry.

Featured speakers

  • James Lowe

    Member of Technical Staff, Anthropic

  • Aidan Patrick

    Member of Technical Staff, Anthropic

  • Nini Mishra

    Public Sector Customer Success, Anthropic

What you’ll learn

  • What you need beyond model access: How to set up your gateway, cost tracking, managed settings and device rollout

  • Who to bring in: for each area, who can say yes and who does the work

  • How to get started: a simple roadmap, plus a template worksheet to fill in for your own department

  • Learn how Claude Managed Agents can run in the AWS environment you already trust

Transform how your organization operates with Claude