On demand

Best Practices for Government: IT Modernization with Claude

Government teams run the services people count on, often on systems decades old. Hear directly from a government technology leader on modernizing a legacy system with Claude, what they learned, and how peers can do it securely.

Featured speakers

  • Chris Tonjes

    Chief Information Officer, DC Department of Employment Services

  • Chesley Chan

    Technical Staff, Public Sector, Anthropic

  • Michael Caracciolo

    Marketing, Public Sector, Anthropic

What you’ll learn

  • Where to start

  • How to keep your team in control

  • How to modernize securely

  • What's new from Claude for the public sector CIOs and IT modernization leaders at U.S. public sector organizations

Transform how your organization operates with Claude