Jan 27, 2027 — 9:00 – 9:45 AM PT

Best Practices for Government: Cyber Defense and Incident Response with Claude

Cyber incidents are on the rise, and defenders need to move faster than ever. But security teams are already stretched, and specialist work like malware analysis takes time they don’t always have. Learn how your analysts can use Claude to build on their skills, start investigations with more context, and focus on the decisions that need their expertise. You’ll leave with best practices and actionable takeaways to try with your own team.

Featured speakers

  • Michael Caracciolo

    Marketing, Public Sector, Anthropic

  • Omkhar Arasaratnam

    Member of Technical Staff, Product Engineering, Anthropic

  • Lizzie Alvarado Ford

    Technical Staff, Public Sector, Anthropic

What you’ll learn

  • Best practices for building Claude into security operations, from malware analysis to incident triage

  • How analysts can start investigations with more context, and check Claude's work before anyone acts

  • How to decide what Claude can see, what it can change, and what people review

  • Actionable takeaways for your first 30 days, including what to measure

Some of this work, like malware analysis, may need approval through our Cyber Verification Program. Availability varies by product.

Transform how your organization operates with Claude