Nov 17, 2026 — 10:00 – 11:00 AM PT

Build Agents with the Claude Platform on Google Cloud

The full Claude Platform is now on Google Cloud. With Claude Models on Google Cloud (Anthropic managed), you can build agents that work with files, run code, use skills and handle long-running tasks, all from the Google Cloud account you already run. Anthropic operates the platform. Your team uses its existing Google Cloud IAM credentials, and usage draws down your Google Cloud commitment on a single Google Cloud invoice.

Join Anthropic and Google Cloud to see what you can build. You’ll watch an agent come together step-by-step, see how setup and governance work in your Google Cloud project, and get your questions answered live in the chat.

Featured speakers

  • Roy Arsan

    Applied AI, Anthropic

  • Ivan Nardini

    Developer Relations Engineer (AI/ML) at Google Cloud

  • Esra Duygun

    Machine Learning & AI Specialist at Google Cloud

What you’ll learn

  • How to get started with your existing Google Cloud IAM credentials, with usage billed on your Google Cloud invoice and drawn down from your commitment

  • How to build an agent with code execution, the Files API, Agent Skills and the Advisor tool

  • How to manage cost and performance with prompt caching and batch processing

Transform how your organization operates with Claude