On demand

Building Agents with Claude Opus 4.8: Live Demos with Letta and Browserbase

Join Charles, CEO and co-founder of Letta and Shrey, growth engineer at Browserbase alongside Omeed, a member of Anthropic's technical staff for an inside look at how they’re using Claude Opus 4.8 to power their agentic products.

In this webinar, they’ll share what makes the model uniquely capable for their use cases, the challenges they navigated, and the design decisions that unlocked the most value. Expect live product demos, honest reflections on what works, and practical takeaways you can apply immediately.

Whether you're evaluating Claude for your product or already building on it, this session delivers practical insights from two teams pushing the frontier of what agents can do.

Featured speakers

  • Omeed Mariani

    Applied AI @ Anthropic

  • Shrey Pandya

    Growth Engineer @ Browserbase

  • Charles Packer

    CEO / Co-Founder @ Letta

What you’ll learn

  • Two live product demos: See Letta and Browserbase demo how they've integrated Claude Opus 4.8 into their products, with real workflows and results

  • Honest lessons learned: Hear what surprised these teams, what didn't work at first, and the decisions that unlocked the most value from the model

  • Q&A with practitioners: Ask your questions to two product builders and an Anthropic team member who work with Opus 4.8 every day

Transform how your organization operates with Claude