On demand

From 0 to 1: How Zingage Built AI-Powered Home Care on Claude

Victor Hunt, Co-founder and CEO, built Zingage from a personal mission into an AI-powered platform serving 400+ home care agencies. In this session, Victor will walk through how his team deployed Claude as the operational backbone for home care, automating scheduling, intake, billing, compliance, and crisis management.

You'll hear firsthand how Zingage navigated the unique challenges of building agentic AI in a regulated, high-stakes environment, and see live demonstrations of the solutions they've built.

Featured speakers

  • Victor Hunt

    Co-Founder and CEO @ Zingage

  • Araba Koomson

    Account Executive @ Anthropic

  • William Hu

    Applied AI @ Anthropic

What you’ll learn

  • From prototype to production in regulated healthcare: How Zingage architected and deployed Claude across 400+ agencies, including what worked, what didn't, and how they built trust in a high-stakes care delivery context

  • Live workflow demonstrations: See Claude automating scheduling, intake, billing, compliance, and crisis management in real time

  • Scaling agentic AI in HCLS: Practical lessons for founders and operators building on Claude in healthcare, with Q&A from both Zingage and Anthropic's Applied AI team

Transform how your organization operates with Claude