On demand

Building Claude Commerce Agents

AI is rapidly changing commerce, and consumer brands and platforms are on the move to respond. In today's webinar, Ali Shazal will walk you through our new blueprints for consumer and merchant agents. He'll unpack reference implementations across retail, travel, telecom, and entertainment, and he'll give you unfiltered advice from his experience working with teams building these experiences on frontier AI. Bring your hardest questions on building, auth, latency, and more. We'll do a live Q&A during the session.

Featured speakers

  • Ali Shazal

    Applied AI @ Anthropic

  • Nick Hernandez

    GTM Lead for Commerce @ Anthropic

What you’ll learn

  • How to get started with the harnesses, patterns, and guardrails for these agents

  • Patterns of successful deployment

  • Key use cases across Industries and applications

Transform how your organization operates with Claude