On demand

Building Long-Running Agents for Finance with Rogo and Claude

During earnings season, an analyst covering around 20 companies can't attend every call. Much of the rest of the work is manual and repetitive, like coordinating across several parties or entering the same data again and again. Many teams still think of an agent as a watchlist alert that sends a notification.

Long-running, event-based agents work differently. They run in the background, wake up when something happens and carry work forward without someone prompting them. In this session, Anthropic and Rogo explore what makes these agents possible, and how Rogo brings them into real financial workflows.

Featured speakers

  • Nathan Wu

    Applied AI @ Anthropic

  • Strib Walker

    Head of Product, Rogo

What you’ll learn

  • What long-running, event-based agents are, and what recent Claude models make possible

  • How to build one: triggers, keeping state across sessions, tools and computer use, and where a person checks in

  • How Rogo built agents for earnings season and manual finance workflows, including lessons and pitfalls

  • How to approach trust, security and rollout, and where to start

Transform how your organization operates with Claude