On demand

Building on the Claude Platform: Claude Fable 5 and model orchestration patterns

The Claude lineup is wider than it has ever been: Fable 5 for frontier reasoning and long-horizon agentic work, Opus 4.8 for everyday complex tasks, Sonnet 5 as the workhorse default, and Haiku for speed and scale. This session gives developers a framework for thinking through how to use Fable as an advisor and when to delegate out to other models.

Join Brad Abrams and Jeremy Hadfield, members of Anthropic’s Technical Staff, for a look at how to build an eval suite from your own tasks and use it to decide which work moves to Fable 5. From there, we walk through the advisor strategy, an orchestration pattern where a smaller, cheaper model does the work and Fable 5 sets the strategy, often matching frontier-level results at a fraction of the token cost. You'll see how the pattern runs on the Claude Platform along with eval results on intelligence and cost.

Who should attend: Heads of AI, platform engineering and architecture leaders who own model strategy and internal evals, and developers building agents and orchestration on the API.

Featured speakers

  • Brad Abrams

    Product Manager, Anthropic

  • Jeremy Hadfield

    Applied AI @ Anthropic

What you’ll learn

  • Build an eval suite scoped to your own tasks, one that survives model upgrades

  • Choose the right model for the right task on the Claude Platform

  • Apply the advisor and orchestrator strategies: when Fable or Opus should plan and delegate while Sonnet and Haiku execute

  • Manage cost with effort levels, prompt caching, batch processing, and task budgets

Transform how your organization operates with Claude