On demand

Building Products on Claude Opus 4.6 — A Customer Success Story with Shortcut and Hex

See what's possible when world-class product teams build on Claude Opus 4.6. Opus 4.6 changed the game for some of Anthropic’s startups. Join Nico, co-founder of Shortcut, and Olivia, product lead at Hex, alongside Carly from Anthropic's team, for an inside look at how two innovative companies are using Opus 4.6 to power sophisticated, complex AI experiences.

In this webinar, you'll hear directly from two product builders who have gone deep on Claude Opus 4.6 in production. They'll share what makes this model uniquely powerful for their use cases, the challenges they navigated, and the design decisions that made the difference. Expect live product demos, honest reflections on what works, and a practical prompting guide from Anthropic to help you get started.

Whether you're evaluating Opus 4.6 for your product or already building on it, this session will give you concrete, practitioner-level insights you can use immediately.

Featured speakers

  • Olivia Koshy

    Product Lead @ Hex

  • Nico Christie

    Co-Founder and Chief Product Officer @ Shortcut

  • Carly Ryan

    Applied AI @ Anthropic

What you’ll learn

  • Two live product demos — See Shortcut and Hex demonstrate how they've integrated Claude Opus 4.6 into their products, with real workflows and real results

  • Beyond code generation — Learn how both companies are using Opus 4.6 for sophisticated, non-coding use cases that push the frontier of what AI can do inside a product

  • Prompting in production — Get Anthropic's practical prompting guide for Opus 4.6 and hear how both teams think about prompting strategy at scale

  • Honest lessons learned — Hear what surprised these teams, what didn't work at first, and the decisions that unlocked the most value from the model

  • Q&A with practitioners — Ask your questions to two product builders and an Anthropic team member who work with Opus 4.6 every day

Transform how your organization operates with Claude