On demand

Building Products on Claude Opus 4.7 — A Customer Success Story with Solve Intelligence and Blitzy

Join founders and product leaders from Solve Intelligence and Blitzy — alongside a member of Anthropic's team — for an inside look at how two innovative companies are using Claude to power sophisticated AI experiences across two frontier domains: intellectual property and the full software development lifecycle.

In this webinar, you'll hear directly from practitioners who have gone deep on Claude in production. They'll share what makes the model uniquely capable for their use cases, the challenges they navigated, and the design decisions that unlocked the most value. Expect live product demos, honest reflections on what works, and practical takeaways you can apply immediately.

Whether you're evaluating Claude for your product or already building on it, this session delivers concrete, practitioner-level insights from two teams pushing the frontier of what AI can do inside a product.

Featured speakers

  • Marius Buleandra

    Applied AI Team @ Anthropic and Former YC Founder

  • Sanj Ahilan

    Co-founder and Chief Research Officer @ Solve Intelligence

  • Sid Pardeshi

    Co-founder & CTO @ Blitzy

What you’ll learn

  • Two live product demos — See Solve Intelligence and Blitzy demonstrate how they've integrated Claude into their products, with real workflows and real results

  • Prompting in production — Get Anthropic's practical prompting guidance and hear how both teams think about prompting strategy at scale

  • Honest lessons learned — What surprised these teams, what didn't work at first, and the decisions that made the biggest difference

Transform how your organization operates with Claude

Building products on Claude Opus 4.7 — A customer success story with Solve Intelligence and Blitzy | Claude by Anthropic