On demand

Building with Claude Code: Inside Notion's AI development workflow

This webinar showcases Notion's partnership with Anthropic in shaping the future of AI-assisted development. We'll explore three key stories: how Notion served as a design partner in Claude Code's early development, providing critical feedback that shaped the product and how Notion's engineering teams deploy Claude Code today across their organization to accelerate development workflows.

Through live demos and candid conversation, we'll share practical insights on leveraging Claude Sonnet 4.5 to transform how developers work—from Notion's engineering leaders who are living this transformation daily.

Featured speakers

  • Wyatt Horan

    Applied AI @ Anthropic

  • Ben Kraft

    Software Engineer, AI Dev Experience @ Notion

  • MJ Felix

    Product Manager @ Notion

  • Sharabesh Ramesh

    Software Engineer @ Notion

What you’ll learn

  • Notion's GenAI infrastructure priorities and how they approach AI development

  • How to use Claude Code with Notion through MCP

  • Notion's experience as a Claude Code design partner and the feedback that shaped the product

  • How Notion engineers use Claude Code in their daily workflows

Transform how your organization operates with Claude

Building with Claude Code: Inside Notion's AI development workflow | Claude by Anthropic