On demand

Building with Claude in Europe: Agent Fundamentals

Join Anthropic and Mesh-AI for a technical deep-dive into building production-ready AI agents with Claude. Learn the fundamentals of agentic AI, explore real-world deployments across European customers, and discover how to evaluate and deploy agents safely, at scale.

Featured speakers

  • Adriaan Engelbrecht

    Applied AI @ Anthropic

  • Steve Bryen

    CTO @ Mesh-AI

What you’ll learn

  • The difference between workflows and agents, the philosophical foundations of “agency”, and what makes truly agentic systems distinct from traditional automation.

  • The technical fundamentals of agent development through hands-on demos.

  • Practical approaches for assessing agentic capabilities and ensuring your agents meet performance benchmarks.

  • How you can leverage Claude Agents in production.

  • Insights from customer deployments across Europe, covering deployment patterns, regulatory considerations, and measurable outcomes.

Transform how your organization operates with Claude