On demand

Building with MCP and Claude Code: Sentry's 0 to 1 Story

Discover how leading organizations are transforming their workflows with Model Context Protocol (MCP) and Claude Code. Join David Cramer, CPO and Co-founder, at Sentry, alongside Jeremy Hadfield and Ilana Nathans from Anthropic as they share real-world implementation stories and practical strategies for success.

In this webinar, David will walk through Sentry's journey adopting MCP and Claude Code—from initial exploration to production deployment. Learn how his team integrated Claude into their development workflows, the challenges they overcame, and the measurable impact on productivity and code quality. You'll hear firsthand insights on building with agentic AI tools and see live demonstrations of the solutions they've built.

Whether you're just getting started with Claude Code or looking to scale your MCP implementation, this session offers actionable takeaways from a technical leader who's been in the trenches.

Featured speakers

  • David Cramer

    CPO and Co-Founder @ Sentry

  • Jeremy Hadfield

    Applied AI @ Anthropic

  • Ilana Nathans

    GTM Team @ Anthropic

What you’ll learn

  • Real customer implementation – Hear David's firsthand account of deploying MCP and Claude Code at Sentry from prototype to production, including their decision-making process, technical architecture choices, team adoption strategies, and lessons learned along the way

  • MCP in action – See live demonstrations of how Sentry uses Model Context Protocol with Claude in the solutions they’ve built.

  • Claude Code workflows – Learn practical use cases for Claude Code in professional development environments, from code review automation to complex refactoring tasks

  • Overcoming challenges – Get honest insights into the obstacles Sentry faced during implementation and the solutions that worked, helping you avoid common pitfalls in your own deployment

  • Q&A with technical experts – Get your questions answered by both a customer practitioner and Anthropic's Applied AI team about scaling agentic AI in your organization

Transform how your organization operates with Claude