On demand

Building with the Claude 5.5 Family: Choosing the Right Model and Getting More from Every Token

Claude Sonnet 5.5 joins Opus 5.5 on the Claude Platform as a faster, lower-cost complement.

In this session, Anthropic’s research team walks through how we built the 5.5 models and what we found in testing. You’ll learn which workloads still gain the most from frontier intelligence, and which are ready to run faster and cheaper.

Then our Applied AI team puts it into practice. We’ll show how to build evals from your own tasks, use them to choose the right model and hill-climb on quality, and bring cost per task down with effort levels, prompt caching, and orchestration. Send your questions when you register or in chat during the session.

Featured speakers

  • Lucas Gonzalez

    Research Product Manager @ Anthropic

  • Ben Lehrburger

    Member of Technical Staff, Applied AI @ Anthropic

What you’ll learn

  • How we built Opus 5.5 and Sonnet 5.5, what we found in testing, and which tasks to run on each

  • How to compare models by cost per task, including a larger model at lower effort against a smaller one at higher effort

  • How to build an eval suite from your own tasks, reuse it as new Claude models ship, and hill-climb on quality

  • How to lower cost per task with effort levels, prompt caching, and orchestration where Opus 5.5 plans and Sonnet 5.5 executes

Transform how your organization operates with Claude