On demand

Claude Code Advanced Patterns: Subagents, MCP, and Scaling to Real Codebases

You’ve completed your first tasks with Claude Code. You know how to give it context, review its output, and land a commit. This session is about what comes next — the patterns that separate teams using Claude Code occasionally from teams that have made it part of how they ship every day.

We’ll go deep on subagents and hooks for orchestrating multi-step work, MCP integrations that connect Claude Code to your internal tools and services, and the context strategies that keep it effective in large, messy, real-world codebases.

Featured speakers

  • Lizzie Alvarado Ford

    Applied AI @ Anthropic

  • Alon Krifcher

    Applied AI @ Anthropic

  • Kacie Jenkins

    Claude Code Marketing @ Anthropic

What you’ll learn

  • How subagents and hooks turn Claude Code into an orchestrator — running parallel tasks, enforcing guardrails, and chaining tool calls without babysitting every step

  • Wiring Claude Code to your internal services with MCP, and knowing when a custom tool is worth building versus when a script will do

  • Strategies for large repos: structuring CLAUDE.md for monorepos, managing context windows across hundreds of thousands of lines, and keeping Claude focused on the task at hand

  • Where teams are putting Claude Code in their CI pipelines — automated PR review, test generation, and the patterns that catch regressions before a human sees them

Transform how your organization operates with Claude