On demand

Claude Code for State and Local Governments

A live, demo-first session on how SLED IT and digital services teams are using Claude Code to understand and safely change legacy systems — and ship new constituent-facing services in days instead of quarters.

State and local agencies don’t have a shortage of engineering work — they have a shortage of engineers who understand the systems they inherited. Benefits eligibility on COBOL. Permitting on aging .NET. Tax and DMV systems whose original authors retired two budget cycles ago. Every mandated rule change is a risk because nobody’s sure what else it touches.

And the same teams are on the hook for new digital services — online applications, status portals, public dashboards — that sit in the backlog while the legacy estate absorbs every available hour.

Anthropic is here to help. Claude Code is Anthropic’s agentic coding tool. It runs in your developer’s terminal, works directly on the repo in front of them, and handles the multi-step engineering work that normally takes a sprint: read and explain an undocumented system, generate the missing tests, make a targeted change with confidence, or scaffold a new service end-to-end.

This session shows the solutions live. We’ll give a brief overview of Claude Code and how State and Local governments are deploying it against real use-cases. Next, we’ll highlight a two part demo that showcases policy change and modernization assessment on a real benefits app. Last we’ll open the floor for your questions.

Featured speakers

  • Michael Lai

    Public Sector GTM @ Anthropic

  • Lizzie Alvarado Ford

    Applied AI @ Anthropic

What you’ll learn

  • Where Claude Code fits in state and local engineering right now — legacy comprehension and documentation, test generation, safe targeted changes, and new-service delivery

  • How terminal-based, repo-local deployment can help you scale beyond pilots.

  • How to get started.

Transform how your organization operates with Claude