On demand

Claude Code Best Practices: Power User Insights from Lightspeed Portfolio Companies

Join Anthropic for an intimate technical session showing Anthropic’s best practices for getting the most from Claude Code.

This exclusive event features real power users sharing advanced techniques, quantified ROI insights, and practical guidance on evolving from traditional coding to AI-powered development supervision. You'll see live demonstrations of subagents, hooks, and advanced workflows that top technical leaders use to 10x their productivity.

Featured speakers

  • Thariq Shihpar

    Claude Code @ Anthropic

  • Adam Mhatre

    Co-founder & CTO @ Photonium

  • Matt Moore

    Founder & CTO @ Chainguard

What you’ll learn

  • Advanced Claude Code techniques - Real implementations of subagents, hooks, and multi-agent workflows from power users

  • ROI and workflow transformation - Quantified productivity gains and before/after development process comparisons

  • Scaling adoption strategies - How senior engineers successfully transition teams from individual contributor workflows to AI supervision

  • Best practices from the field - Proven patterns from companies spending $10k+/year on Claude Code

Transform how your organization operates with Claude