On demand

Claude Code in Financial Services: From Analyzing Data to Modernizing Legacy Systems

Join Anthropic's technical leaders and our internal finance team for an exclusive deep dive into how Claude Code transforms financial services development workflows.

See live demonstrations of real-world applications including how to analyze massive trading datasets, create forecasts, and migrate legacy COBOL systems to the cloud.

Learn proven best practices from major banks and get actionable guidance on achieving faster migrations and reducing manual code review overhead.

Featured speakers

  • Janak Sevak

    Applied AI @ Anthropic

  • Dante Delemos

    Financial Services, Anthropic

  • Aaron Slodowitz

    Finance and Strategy, Anthropic

What you’ll learn

  • Financial services best practices: Proven workflows for trading data analysis, risk modeling, and regulatory compliance

  • Legacy code modernization: Practical approaches to COBOL-to-cloud migrations and mainframe modernization

  • Live demonstrations: Real examples of Claude Code tackling complex financial datasets and system architectures with quantified improvements in migration speed and code efficiency

Transform how your organization operates with Claude