On demand

Claude Code for Financial Services: Learn from Boris Cherny, Head of Claude Code

Join Boris Cherny, the inventor of Claude Code, for a hands-on session built for FSI engineering teams.

See live demonstrations of Claude Code and Agent SDK powering real workflows, from SWE agents that accelerate development to compliance and claims agents that automate complex review processes.

You'll also hear how other financial services teams are putting these tools into production and learn practical approaches you can apply to your own deployments.

Target Audience: Technical teams looking to deepen their Claude Code deployments

Featured speakers

  • Boris Cherny

    Head of Claude Code @ Anthropic

  • Brigitte Canty

    GTM for Financial Services @ Anthropic

  • Charmaine Lee

    Applied AI @ Anthropic

What you’ll learn

  • How to build agents for FSI workflows using Claude Code and Agent SDK

  • Best practices for deploying SWE, compliance, and claims agents in production

  • Practical approaches other financial services engineering teams are using to accelerate development

Transform how your organization operates with Claude