On demand

Claude Code for Semiconductor Teams: Live AMA with Anthropic’s Applied AI Team

Join Anthropic’s Applied AI team for a session built specifically for semiconductor engineers and leadership — whether you’re in design, verification, physical implementation or driving AI innovation across the organization.

Learn how leading hardware and software engineering teams are moving beyond autocomplete to build AI-native semiconductor workflows that compress SDLC timelines and accelerate manufacturing R&D.

Bring your questions! This is an open AMA — ask Eric, Mahima, and Jeff anything about what’s working, what’s not, and where Claude’s capabilities are heading.

Featured speakers

  • Eric Burns

    Applied AI @ Anthropic

  • Mahima Rupakula

    Applied AI, Hardware Design @ Anthropic

  • Jeff Garcia

    GTM @ Anthropic

What you’ll learn

  • What “project-level task execution” looks like in practice for hardware design workflows, and why it’s a step change beyond line-level autocomplete

  • How to integrate Claude Code into your existing engineering environment using MCP servers

  • Where Claude’s capabilities are for semiconductor use cases and what’s on the roadmap

Transform how your organization operates with Claude