On demand

Claude Code: Foundations

New to Claude Code? You’re in the right place.

Join Anthropic's Claude Code specialist team for a hands-on introduction to Claude Code—the agentic coding tool that lives in your terminal and your repo. In one hour, we'll go from a cold install to a fixed bug, teach Claude the rules of your codebase, and show how teams scale a single agent into a fleet. Live demos throughout, run against a real service.

What you’ll learn

  • What Claude Code is and how to hand it your first task: installing the CLI, pointing it at a real repo, running the agentic loop (read, plan, act, observe) on a live bug, and using plan mode to review the strategy before it executes.

  • Teach Claude Code how your codebase works: claude.md as the project briefing, /init and /clear to manage context, and skills, plugins, and sub-agents that encode your team's standards and best practices.

  • Scale from one agent to a fleet: connect to your existing systems via MCP (Jira, GitHub, internal databases), choose the right model for the job (Opus for planning, Sonnet for daily execution), and move from solo one-off tasks to parallel agent teams as your needs grow.

Transform how your organization operates with Claude