Multiple dates

Claude Code: Foundations

New to Claude Code? You’re in the right place.

Join Anthropic's Claude Code specialist team for a hands-on introduction to Claude Code—the agentic coding tool that lives in your terminal and your repo. In one hour, we'll go from a cold install to a fixed bug, teach Claude the rules of your codebase, and show how teams scale a single agent into a fleet. Live demos throughout, run against a real service.

What you’ll learn

  • What Claude Code is and how to hand it your first task: installing the CLI, pointing it at a real repo, running the agentic loop (read, plan, act, observe) on a live bug, and using plan mode to review the strategy before it executes.

  • Teach Claude Code how your codebase works: claude.md as the project briefing, /init and /clear to manage context, and skills, plugins, and sub-agents that encode your team's standards and best practices.

  • Scale from one agent to a fleet: connect to your existing systems via MCP (Jira, GitHub, internal databases), choose the right model for the job (Opus for planning, Sonnet for daily execution), and move from solo one-off tasks to parallel agent teams as your needs grow.

Transform how your organization operates with Claude