On demand

Claude Code in an Hour: A Developer's Intro

Claude Code lets you delegate real coding work directly from your terminal — exploring codebases, writing and running tests, fixing bugs, and committing code, all while keeping you in control at every step.

This hands-on session is built for developers who are comfortable in a terminal and have some coding experience, but are new to Claude Code. No AI expertise required — just bring a codebase you care about.

We'll walk through how Claude Code actually works under the hood, see it tackle a real development task end-to-end in a live demo, and leave with everything you need to start using it today.

Featured speakers

  • Harry Liu

    Applied AI @ Anthropic

  • Emily Gray

    GTM @ Anthropic

  • Ali Shazal

    Applied AI @ Anthropic

What you’ll learn

  • How Claude Code went from autocomplete to autonomous agent — and what that means for your daily workflow

  • Get Claude Code installed and running in minutes, and understand how to give it the right context from day one

  • See how CLAUDE.md, smart prompting, and structured workflows help you build a persistent, project-aware setup from day one

  • A live demo walking through a complete task: exploring code, debugging, testing, and shipping a commit

Transform how your organization operates with Claude