On demand

Claude Code for Healthcare: How Physicians Build with AI

Healthcare workers are using Claude Code to build tools for patient care. See what they've made, and get your questions answered by Anthropic's Claude Code team.

The capabilities that make Claude Code effective for software development also map well to clinical and scientific workflows. Discover how healthcare professionals, like Dr. Graham Walker and Dr. Michał Nedoszytko are using Claude Code (and the latest, Claude Cowork) to build clinical applications without extensive coding backgrounds. You’ll walk away with insights and concrete examples of how to get started building today.

Featured speakers

  • Graham Walker, MD

    Emergency Medicine Physician, Co-founder of MDCalc & Offcall

  • Michał Nedoszytko MD, PhD

    Cardiologist @ Cliniques de l’Europe, Claude Code Hackathon Winner

  • Daisy Hollman

    Claude Code Team @ Anthropic

What you’ll learn

  • Live demos of physician-built solutions: See what practitioners have built with Claude Code, including the clinical and administrative problems they're solving

  • Discuss safety and verification in clinical contexts: Learn how physicians are approaching auditability, compliance, and output traceability when building with Claude Code

  • Open Q&A with Anthropic's Claude Code team: Get your technical questions answered about applying Claude Code in healthcare environments

Transform how your organization operates with Claude

Claude Code for healthcare: How physicians build with AI | Claude by Anthropic