Multiple dates

Claude Code, Level 1: From Ticket to Pull Request

Take a ticket to a reviewed pull request in 90 minutes.

This free 90-minute virtual workshop from Anthropic puts you in Claude Code on a real codebase, not a to-do app: a fintech merchant console you've never seen and a real ticket. One topic at a time, you'll learn the habits that make Claude Code work on any codebase: set the context first with a CLAUDE.md, manage your context, plan before you build, turn what you repeat into a skill, and let subagents and hooks check the work. Claude Code experts are on the call to answer questions and unblock you.

What you'll do

  • Set the context first: clone the repo, have Claude Code map it, then set up a CLAUDE.md with your team's standards
  • Manage your context: see what fills the context window, and pick the right model and effort for the work
  • Plan, then build: agree on the change in plan mode, then let Claude Code build it and run the tests
  • Write your first skill: teach Claude Code your team's pull request format and open the pull request with it
  • Put checks in place: run /code-review, build a subagent that reviews against your standards, and add a hook that blocks a bad push

Who should attend:

  • Software engineers, tech leads, engineering managers and directors across platform, product, infrastructure and developer experience
  • Engineers who ship in codebases they didn't write
  • You're new to Claude Code, or you've only used Claude in chat for coding questions

What you’ll learn

By attending, you’ll leave with:

  • A ticket taken from first read to a reviewed pull request with Claude Code

  • A CLAUDE.md and a skill you wrote yourself

  • A review subagent and a hook that blocks a bad push

  • The first thing to run on your own repo right after the session, and a clear path to Level 2

Transform how your organization operates with Claude