Multiple dates

Claude Code, Level 2: From One Change to Whole Projects

Delegate the project, not the task.

At Level 1 you took one ticket to a reviewed pull request. In this free 90-minute virtual workshop from Anthropic, built for technical individual contributors and leaders across engineering, IT, data, AI and product, you’ll hand Claude Code a whole project of your own. You’ll turn a goal into a spec, have Claude Code write the tests first and build until they pass, split the work across subagents, review every pull request automatically, and put recurring work on a schedule so it’s waiting for you when you log on. Claude Code experts are on the call to answer questions and unblock you.

What you'll do

  • Spec the whole project: Claude Code interviews you and turns your goal into a spec, split into pieces, each with acceptance criteria
  • Tests first, then hand it off: have Claude Code write the failing tests from the spec, then build until they pass, with fewer stops for approval
  • Split the work: run the pieces in parallel with subagents, then bring them back together
  • Review every pull request: write a REVIEW.md and set up automated code review in GitHub, so every pull request gets reviewed, not just yours
  • Have it done before you log on: put recurring work on a schedule, so Claude Code triages new issues overnight and opens draft pull requests for the small ones

Who should attend:

  • Technical individual contributors and leaders, from engineers and data scientists to engineering managers, directors and CTOs, in engineering, IT and infrastructure, data, AI or product
  • You've finished Claude Code, Level 1, or you already use Claude Code hands-on
  • You've had early wins with Claude Code and are ready to hand it whole projects

Before you come:

You should be comfortable with what Level 1 covers: CLAUDE.md, plan mode, skills, subagents, hooks and /code-review, either from Level 1 or from your own use. Set up your laptop before you join: Claude Code installed and signed in with any paid Claude plan (use your company’s if you have one), plus git and Node. You’ll also need a GitHub account that can add a GitHub Action to a repo. Run your first prompt before the session starts, so you’re ready to build from the first minute. Bring one engineering project you’d like to hand off, and work in your own repo where your company allows it. If it doesn’t, use our practice repo, so no company code is needed.

The workshop is free; you’ll need any paid Claude plan to follow along. Register to save your spot, and we'll send you the link to join.

What you’ll learn

By attending, you’ll leave with:

  • Your own project specced, with its first piece built, tested and in a reviewed pull request

  • A REVIEW.md and automated code review on every pull request

  • A scheduled run that has work waiting for you each morning

  • Your next project to hand off and one measure to track for 30 days

Transform how your organization operates with Claude