On demand

Claude Code Live: Origin story, live demos, & best practices

Join the creators of Claude Code for a behind-the-scenes look at Anthropic's first AI agent. In this technical session, you'll hear directly from the creators of Claude Code about its development journey and the challenges overcome. We’ll also dive into demos of Claude Code in action, showcasing best practices for bringing Claude Code into existing workflows and how to use it in real codebases.

Featured speakers

  • Cat Wu

    Head of Product, Claude Code @ Anthropic

  • Boris Cherny

    Head of Claude Code @ Anthropic

  • Cal Rueb

    Member of Technical Staff at Anthropic

What you’ll learn

  • The origin story and development process behind Claude Code

  • Best practices for integrating Claude Code into existing development workflows

  • Live demonstration showing Claude Code working with real-world codebases

Transform how your organization operates with Claude