On demand

Maximizing Value from Claude Code

The same completed task can cost two very different amounts depending on how you are using Claude Code.

In this session, we'll walk through where a session's tokens actually go — what decides the price of a token, what decides how many you send, and the handful of habits and settings that separate an efficient session from a wasteful one.

Featured speakers

  • Lydia Hallie

    Member of Technical Staff @ Anthropic

What you’ll learn

  • How to pick the right model and effort level. Learn a simple heuristic for each dial: didn't know enough → larger model; didn't try hard enough → higher effort.

  • How to cut the cost of long sessions. Learn when to /clear, /compact, and /rewind so you're never paying to re-send a finished task.

  • How to get the most out of prompt caching. Identify which changes break the cache (model, effort, fast mode) and the right moments to make them, so your history keeps costing a tenth of input price.

  • How to keep your context lean. Quiet noisy commands and hand high-output jobs to subagents so only the answer comes back.

  • How to stop paying for startup context you don't use. Learn the ten-minute cleanup that pays off in every session after — run /context to see what CLAUDE.md and MCP servers add to every turn, and cut what doesn't belong.

Transform how your organization operates with Claude