On demand

Claude Code for Service Delivery: Learn from Boris Cherny, Head of Claude Code

Join Boris Cherny, the inventor of Claude Code, for a session dedicated to professional services delivery teams.

See live demonstrations of Claude Code powering real modernization workflows - from COBOL-to-cloud migrations that compress months into weeks.

There’s also dedicated time for Q&A with Boris so you can hear the latest from the founder of Claude Code.

Featured speakers

  • Boris Cherny

    Head of Claude Code @ Anthropic

  • Janak Sevak

    Applied AI @ Anthropic

  • Katey Gama

    GTM, Industries @ Anthropic

What you’ll learn

  • How the best delivery teams are using Claude Code to transform client outcomes

  • How to deliver full legacy modernizations with Claude Code

  • What's different about Claude Code's approach to long-horizon, complex migrations vs. other tools

Transform how your organization operates with Claude

Claude Code for service delivery: Learn from Boris Cherny, head of Claude Code | Claude by Anthropic