Multiple dates

Claude Code: Advanced

Multiple sessions available. Choose your preferred date and time on the form.

You already use Claude Code every day. This is the session that turns you into the person your team asks how you did that. In 90 hands-on minutes with Anthropic's Claude Code specialists, we go deep on the two things that separate casual users from power users: engineering the context Claude works with, and multiplying yourself through agent orchestration — subagents, parallel sessions, and agents that finish long-running work while you're in a meeting. You'll work in a real codebase the whole time and leave with configurations you can commit to your repos that same afternoon.

What you’ll learn

  • Context that compounds — CLAUDE.md done right (including nested, per-directory memory), Plan Mode for high-stakes changes, and skills that turn your team's tribal knowledge into something Claude just knows.

  • Claude wired into your world — MCP servers for the tools and data Claude can't see from the filesystem, plus the plugins and GitHub app worth installing on day one.

  • Guardrails you can trust — permission modes and hooks that enforce your rules deterministically, so you can hand Claude more rope without holding your breath.

  • Agent orchestration — subagents, custom agents, parallel sessions with git worktrees, and loops for long-running work — plus the judgment for when to reach for which.

Transform how your organization operates with Claude