On demand

Claude Corps Cohort 2: How to Become a Host Organization

A lot has changed since you applied to host Claude Corps fellows, and we want you to have what you need for what comes next. Join Anthropic, CodePath and Social Finance for a live walkthrough of the Cohort 2 timeline, the revised intake interview process that opens October 12, how selection and matching work, and what the agreements and grants involve. Both sessions cover the same content, and everyone who registers gets the recording.

Featured speakers

  • Christian McIntire

    Customer Success @ Anthropic

  • Chris Coleman

    Chief Product Officer, CodePath

  • Jake Edwards

    Managing Director, Impact Investments, Social Finance

What you’ll learn

  • The Claude Corps journey: the Cohort 2 timeline, from intake in October to Basecamp and your fellow's start in late February 2027

  • The revised intake interview: who should complete it, what it covers, and how to prepare before it opens October 12 (due October 23)

  • Selection and matching: how and when decisions are made, and how your organization will meet and be matched with fellows

  • Contracts and grants: what host organizations sign with CodePath and Social Finance, and when

  • Open Q&A: bring your questions about hosting, intake, matching and contracts

Transform how your organization operates with Claude

Claude Corps cohort 2: How to become a host organization | Claude by Anthropic