On demand

Claude Cowork in an Hour: Where do I start?

You've heard what Claude Cowork can do. You've maybe even opened it. And then, nothing. Not because it's hard to use, but because "it can do anything" is surprisingly hard to act on when you've got forty things due and no idea which one to hand over first.

This is the session for that moment. We'll run a few tasks from start to finish. You'll see the difference between a prompt that gets you something usable and one that hands the work right back to you. And you'll leave with a simple way to look at your own to-do list and know what goes to Claude Cowork next. By the end of the hour you'll know how to run your first real task and exactly where to go next.

No prerequisites. No setup. Just the answer to the question in the title.

WHO IT'S FOR

Anyone who has access to Claude Cowork and isn't sure what to do with it yet. Individual contributors, team leads, people rolling it out to their department — if you're past "what is this" and stuck on "what now," this is your hour.

Featured speakers

  • Matt Piccolella

    Product @ Anthropic

  • Amelia Pedone

    Customer Success @ Anthropic

What you’ll learn

  • A few tasks worth handing off today — the pattern that makes a task a good fit, so you can spot the next ones on your own

  • What a good ask looks like — and the small details that turn "here's a rough start" into "here's the thing, done"

  • How to give Claude access to your actual work — Drive, email, Slack — so it's working with real context, not guessing

  • A quick framework for picking your next task — what's worth handing off, what's faster to do yourself, and how to tell the difference before you start

  • The one question to ask yourself before you start any task, so Claude Cowork becomes the default instead of the afterthought

Transform how your organization operates with Claude