Oct 20, 2026 — 9:00 AM PT

Claude for Financial Advisors: Your Cowork Security and Compliance Questions, Answered

Your advisors want to use Claude for Financial Advisors. Before you turn on Cowork and connect it to your CRM, custodian and portfolio systems, you need to know exactly how client data is handled, what your admins control and how it fits your compliance obligations. After our launch webinar, we compiled the security and compliance questions wealth management firms asked us most. In this session, Anthropic’s Dor Fledel answers them one by one, then takes your questions live.

Featured speakers

  • Dor Fledel

    Product @ Anthropic

What you’ll learn

  • How client data and PII are handled in Cowork and through connectors, including retention, model training and Anthropic's access to your data

  • Which admin controls are available for connectors and plugins: read vs. write access, permissions and how to revoke them

  • What audit, logging and supervision options are available today

  • How protections differ by plan, and what documentation is available for your vendor diligence review

Transform how your organization operates with Claude