On demand

Claude for Business Development Representatives

See the Claude Cowork workflows Anthropic's business development team runs every week. John Albert and Taylre Duarte will walk through how they turned an inbox that grew from 50 emails a day to hundreds into one that drafts replies automatically — ready for rep sign-off. Then they'll show the overnight account sweep that checks accounts for warm signals like hiring intent and funding news, so the team already knows where to focus.

Featured speakers

  • John Albert

    Sales Development @ Anthropic

  • Taylre Duarte

    Head of Global Sales Development @ Anthropic

What you’ll learn

  • How to get started. Set up Claude Cowork with the connectors and skills your business development workflows need.

  • Two workflows, built live. The first turns an inbox that grew from 50 emails a day to hundreds into one that drafts replies automatically — in your tone, your format, ready for your sign-off. The second runs overnight across every account, pulling hiring intent, funding news, and other warm signals so your BDRs start the day knowing exactly where to focus.

  • How to create a repeatable workflow for your team. Turn hours of manual account research into an outreach-ready workflow your team can build with the same connectors and skills.

Transform how your organization operates with Claude