On demand

Advancing Claude for Financial Services

Join us for an exclusive look at how leading financial services institutions are transforming their operations with Claude. See live demonstrations of real-time market intelligence, native Excel workflows, and autonomous execution capabilities, as well as hear directly from financial services industry leaders on how they’re driving AI transformation at scale.

Whether you're evaluating AI for your team or scaling existing deployments, you'll leave with practical insights on achieving measurable outcomes in deal execution, investment analysis, risk management, and operational efficiency.

Featured speakers

  • Cristina Pieretti

    GM & Head of Digital Content & Innovation @ Moody’s

  • Endri Mani

    Managing Director & Head of Commercial Innovation @ RBC Capital Markets

  • Andrew Leventhal

    Principal Applied AI @ The Carlyle Group

  • Josh Street

    Chief Information Officer @ Amwins

  • Nicholas Lin

    Head of Product for Financial Services @ Anthropic

  • Eleanor Dorfman

    Head of Industries @ Anthropic

What you’ll learn

  • Gain firsthand perspectives from Anthropic's leadership on the future of AI in financial services

  • Learn from executive viewpoints across leading financial institutions and Anthropic partners as they share their AI adoption experiences

  • See Claude's specialized financial intelligence and capabilities in action, addressing actual challenges faced by teams across the industry

Transform how your organization operates with Claude