On demand

Claude for Investing Teams

Investing runs on documents: CIMs, data rooms, filings, models, memos, LP letters. This session shows investment professionals at private-markets firms how Claude handles that work in practice, across the workflows deal teams run every day. We'll walk live through deal screening, diligence, portfolio monitoring, and reporting using Claude Cowork and the Office Agents for Excel, PowerPoint, Word, and Outlook, as well as proven best practices on how to roll Claude out to investment teams at real firms like Apollo.

Who is this for? Deal teams, analysts, portfolio operations, and IR professionals at private-markets firms. Whether you're just getting started with Claude or looking to scale it across your team, you'll leave with a concrete picture of what works and where to begin.

Featured speakers

  • Peter Nolan

    Head of Asset & Wealth Management @ Anthropic

  • Jonathan Kim

    Asset & Wealth Management GTM @ Anthropic

  • Victoria Yeow

    Private Equity Principal @ Apollo

What you’ll learn

  • How Claude works inside and across Excel, PowerPoint, Word, and Outlook to address use cases such as deal screening, going from diligence to IC, portfolio monitoring, and reporting & LP communications

  • How to encode your screening criteria and memo formats once so the whole team gets the same output

  • Real demos and adoption best practices from real firms such as Apollo

Transform how your organization operates with Claude