On demand

Claude for Legal teams

Watch Claude Cowork tackle the legal work that eats up your week. We'll show how in-house teams and firms are using Cowork across contract review, drafting, and day-to-day document work — and take your questions on what it looks like to actually roll it out.

Featured speakers

  • Maggie Russo

    Applied AI @ Anthropic

  • Mark Pike

    Legal Counsel @ Anthropic

  • Grace Stewart

    GTM @ Anthropic

What you’ll learn

  • A hands-on demo of Cowork working through real legal documents — redlining, extraction, comparison, and drafting

  • Where Cowork fits in a legal workflow: handling the first-pass review so your team's time goes to the calls that actually need a lawyer

  • Practical answers on security, data privacy, and the rollout questions your IT team and GC are going to raise

Transform how your organization operates with Claude