On demand

Claude for Life Sciences: Accelerating Discovery from Hypothesis to Breakthrough

Join us for an exclusive look at how leading pharmaceutical companies and research institutions are transforming their R&D operations with Claude. See live demonstrations of hypothesis generation, protocol optimization, and bioinformatics analysis capabilities, as well as hear directly from life sciences industry leaders on how they're driving AI transformation at scale.

Whether you're evaluating AI for your research teams or scaling existing deployments, you'll leave with practical insights on achieving measurable outcomes in drug discovery, experimental design, literature analysis, and research efficiency.

Featured speakers

  • Ashu Singhal

    Co-Founder and President @ Benchling

  • Cyril Zaidan

    AI Product Lead @ Sanofi

  • Sarah Nam

    VP, AI Strategy and Partnerships @ AbbVie

  • Waheed Jowiya

    Digitalisation Strategy Director @ Novo Nordisk

  • Scott Ogden

    Head of AI Labs @ Genmab

  • Jonah Cool

    Head of Life Sciences Partnerships, Anthropic

  • Eric Kauderer-Abrams

    Head of Life Sciences @ Anthropic

What you’ll learn

  • Gain firsthand perspectives from Anthropic's leadership on the future of AI in life sciences research

  • Learn from executive viewpoints across leading pharmaceutical companies and Anthropic partners as they share their AI adoption experiences

  • See Claude's specialized life sciences capabilities in action, addressing actual challenges faced by research teams across the industry

Transform how your organization operates with Claude

Claude for Life Sciences: Accelerating discovery from hypothesis to breakthrough | Claude by Anthropic