On demand

Claude for Marketing Ops and Analytics

Two members of Anthropic's marketing team, Ian Chan and Annabel Custer, will show the Claude Cowork workflows they run every week. They'll walk through how they rebuilt a weekly metrics report that used to take two days and now takes two hours. Then they'll walk you through the campaign ops intake process and show an example of a fully automated webinar build that completes steps across multiple systems.

Featured speakers

  • Annabel Custer

    Campaign Operations @ Anthropic

  • Ian Chan

    Marketing Operations & Analytics @ Anthropic

What you’ll learn

  • How to get started: setting up Claude Cowork with the connectors and skills your marketing ops workflows need.

  • Learn how to build two workflows. One is a weekly metrics report that used to take two days and now takes two hours to put together. The other is a fully automated campaign intake process featuring a webinar build, using systems like Slack, Salesforce, HubSpot, and Goldcast.

  • How to turn your reports into shareable dashboards and follow-up tasks your team can act on.

Transform how your organization operates with Claude