On demand

Claude for Nonprofits: A Staff Guide to Making Claude Useful on Day One

Most nonprofit staff on Claude use it the same way: open a chat, paste something in, get a decent but generic answer, and go back to doing it by hand. It isn’t you. The work that matters lives in your files, your donor records and your colleagues’ heads, and Claude can’t see any of it yet.

This 45-minute session for staff is built to be useful the same day. Bring the piece that’s due (for most people right now, the year-end appeal). On a made-up nonprofit’s data, and with you doing the first step alongside us, Claude learns where your things live and how your organization writes. You see what changes when the tool your work lives in is connected, and the Claude for Nonprofits skills already in your account take that piece from plan to a draft in your voice. You leave with one piece to send this week, one thing to do again next week, what your AI use policy lets you put in, and a short note for whoever manages your account. Team and Enterprise both covered and labeled.

Can’t make it live? Register and we’ll send the recording.

Featured speakers

  • Maria Wang-Faulkner

    Partner Success Manager, Beneficial Deployments @ Anthropic

What you’ll learn

  • How to tell Claude once where your things live and how your organization writes, so the next draft starts from your context instead of a blank page, and what memory does and doesn't keep.

  • What changes once the tool your work lives in is connected, how to connect it, and what to ask your admin to switch on if you can't yet.

  • How the Claude for Nonprofits skills already in your account take the piece that's due — a GivingTuesday appeal in the session — from plan to a checked draft in your organization's voice, and the same pattern for a grant report or a board update.

  • What your organization's AI use policy lets you put in, the one thing to ask your admin for, and the one thing to do again next week so it sticks.

Transform how your organization operates with Claude