On demand

Claude for Nonprofits: An Admin’s Guide to Data Handling and AI Policy

For the admin in charge of your nonprofit’s Claude settings: answer “how does Claude handle our data?” in writing, put a one-page AI use policy in place, and invite your staff with confidence.

Many teams hold off inviting staff until someone writes down how Claude handles their data and what staff may use it for. This session does both, as a live walkthrough of the Claude Academy tutorial, Claude for Nonprofits: Data handling and your AI use policy. At every step we say whether it applies to Team, Enterprise or both.

Featured speakers

  • Maria Wang-Faulkner

    Partner Success Manager, Beneficial Deployments @ Anthropic

What you’ll learn

  • Answers in writing to how Claude handles your data on Team and Enterprise, with links to the public pages your ED, board or counsel can check.

  • The one-page AI use policy template (what is encouraged, off-limits, or needs asking first) and how to get it drafted and signed in a week, starting from an easier way to get staff input.

  • The few steps needed to roll it out, and a short note to send staff when you invite them.

  • How to think about donor, client and health information, and where HIPAA-readiness applies (Enterprise only).

Transform how your organization operates with Claude