On demand

Claude for Nonprofits: Moving Your Workflow Beyond Chat

A live, hands-on session on what comes after chat — Projects, Skills, and Connectors — shown on real nonprofit workflows so you can see exactly what changes at each step.

Chat is the fastest way to get something useful out of Claude. It’s also where most nonprofit teams stop — which means every conversation starts from zero, output depends on whoever’s writing the prompt, and the techniques your best people figure out never reach the rest of the team.

The teams getting outsized value have moved at least one workflow past chat. A Project that holds your grant context so no one re-explains the program. A Skill that codifies your best prompt so everyone gets the good version. A Connector that pulls donor data straight from the source instead of a pasted CSV.

This session shows that ladder live. We’ll take grant writing and run the same input through Chat, a Project, a Skill, and a Connector, pausing at each step to name what changed. Then we’ll run donor data analysis through the same pattern more quickly to prove it transfers. You’ll finish by opening your own Claude, pasting a prompt we give you, and finding out which of your workflows to move first.

Then we open the floor.

Featured speakers

  • Melissa Heinz

    Beneficial Deployments @ Anthropic

What you’ll learn

  • Why work in chat doesn’t compound — and what changes the moment you add a Project, Skill, or Connector

  • The same nonprofit workflow run four ways, live, so the difference is visible, not theoretical

  • A copy-paste prompt that looks at your own Claude usage and tells you what to move past chat first

Transform how your organization operates with Claude