On demand

Claude for Security Leaders: Cyber 101 Virtual Workshop with Tenex

Join Anthropic and our partner Tenex for a 90-minute live session on what changed in security this year and what to do about it. This is a 101, so you don’t need to have used Claude before. You’ll get the big picture first, then watch a live demo of Claude Security. Then you’ll work alongside us and leave with a triage workflow you can use with your team the next day.

Who should attend
Security leaders and practitioners who are new to using Claude for security work, including:

  • Security operations and incident response
  • Application and product security
  • Cloud and infrastructure security
  • Identity and access management
  • Vulnerability management
  • Governance, risk and complianceNo coding experience is needed.

What you’ll learn

  • Where the frontier is. JJ Englert from Tenex walks through what changed this year: why an exploit that used to take weeks can now take an hour, why defense has to be a loop and not a queue, and where your team’s judgment still matters most.

  • How Claude Security works. See how Claude Security finds a vulnerability, checks that it’s real and tracks it until it’s fixed, plus a demo of the Claude Security plugin.

  • Where to start. Why to begin with one important app you can fix fast, and the questions that decide which finding goes first.

  • How to triage a week of findings, hands-on. Work with Claude to sort a realistic week of security findings, rank what matters and decide who fixes what. Our team will be live in the chat to help. All practice data is fictional.

  • What to take home. The triage skill and prompts from the session, ready to use with your team, and a clear first step.

Transform how your organization operates with Claude