Multiple dates

Claude for Security Leaders, Level 2: From Findings to Fixes at Scale

Run security with Claude, not just a scan.

At Level 1 you took one flaw from scan to a draft fix. In this free 90-minute virtual workshop from Anthropic, built for security individual contributors and leaders, you’ll hand Claude the bigger project. Put a threat model to work, burn down a realistic scanner backlog, fix findings with tests and pull requests, and hunt down every other place the same flaw lives. Everything runs as a guided browser simulation of the Claude Security plugin (beta) on a practice app, so there’s nothing to install.

What you'll do

  • Make the threat model drive the scan: start from a threat model for the practice app, correct what it gets wrong about trust, and see what a rescan changes in a demo
  • Burn down a backlog: check a scanner backlog against the code, group repeats by root cause, rank what matters using your threat model and assign owners
  • Fix with proof: get a failing test, a drafted patch that a separate agent reviews, and a pull request a person approves
  • Hunt the variants: turn a finding into a Semgrep rule, then see Claude search the whole app for every other place the same flaw lives and rank what it finds

Who should attend:

  • Security individual contributors and leaders, from engineers, analysts and architects to managers, directors and VPs, in application and product security, security engineering, security operations, cloud and infrastructure security, or DevSecOps
  • Engineering leaders who own the security of their code
  • You've finished Cyber Level 1 or you already use Claude for security work, and you have a backlog, a scanner or a release process you want Claude to help with

What you’ll learn

By attending, you’ll leave with:

  • A threat model you can correct and reuse on every scan

  • A repeatable way to check, rank and assign a scanner backlog

  • A fix workflow that ends in a tested, reviewed pull request

  • A sample Semgrep rule to adapt for your own code, and a ranked list of every place the flaw lives in the practice app

Transform how your organization operates with Claude