On demand

Claude for Work: Unlocking the power of Claude with research and the Google Workspace integration

Join us for an exclusive look at Claude’s newest capabilities: Research and Google Workspace integration. In this session, you'll see how Claude transforms from a helpful assistant to a powerful collaborator that delivers insights in minutes. Product Lead Scott White will share the vision behind these features, followed by our Applied AI team demonstrating how Claude can now search across your Google mail, calendar, documents and the web to deliver comprehensive, well-cited answers. Attendees will get guidance on utilizing these tools within their organization.

Featured speakers

  • Hannah Moran

    Applied AI at Anthropic

  • Scott White

    Head of Product, Enterprise @ Anthropic

What you’ll learn

  • How Claude uses Research to conduct multiple searches across your connected internal data and the web

  • Live demonstrations showing Claude analyzing emails, calendar events, and documents alongside web searches

  • Implementation guidance for administrators enabling these features across your organization

Transform how your organization operates with Claude

Claude for Work: Unlocking the power of Claude with research and the Google Workspace integration | Claude by Anthropic