On demand

How to transform work with Claude for Excel and Claude for PowerPoint

With significant new improvements such as Claude Opus 4.6, Cowork, Claude for Excel and Claude for PowerPoint, Claude is now purpose-built for the workflows that matter most for finance analysts, consultants, and many more. Now anyone can move from raw data to building polished, publication-ready outputs with a strong thinking partner in Claude.

Get an exclusive first look at what's possible, where you’ll hear directly from customers on delivering analyst-grade outputs with greater speed, precision, and quality than ever before.

Featured speakers

  • Endri Mani

    Managing Director & Head of Commercial Innovation @ RBC Capital Markets

  • Mikkel Krenchel

    SVP and Co-Head of Generative AI Business Strategy and Transformation @ D.E. Shaw

What you’ll learn

  • Learn about the latest updates that turn Claude into a powerful collaborator to speed up your most important work

  • See how Claude in Excel and PowerPoint help you deliver publication-quality workbooks and slides in hours, not weeks

  • Watch how teams at leading financial firms are using Claude to compress analyst-grade modeling, formatting, and presentation work

Transform how your organization operates with Claude