On demand

Claude in Microsoft Foundry: Building agents for production

Claude models are now generally available in Microsoft Foundry. This session focuses on building for production.

If you are a developer or architect who is past the experimentation stage and ready to move your Claude-powered agent into production on Azure, this webinar is for you. With Claude now generally available in Microsoft Foundry, teams can access Claude models through their existing Microsoft relationship, with billing, authentication, and commitment retirement all handled through Azure. We'll walk through how to deploy Claude models in Microsoft Foundry, connect them to real business workflows, and apply the governance and observability controls that production systems require.

Featured speakers

  • Caroline Matthews

    Applied AI @ Anthropic

  • Keiji Kanazawa

    Principal PM @ Microsoft

What you’ll learn

  • Choose the right Claude model for your use case, performance requirements, and budget

  • Deploy and authenticate models quickly using Microsoft Foundry and Microsoft Azure

  • Use foundational APIs including prompt caching, extended thinking, and tool streaming to build agents that handle real workflows

  • Apply governance, observability, and cost controls to manage production deployments at scale

Transform how your organization operates with Claude