Nov 12, 2026 — 10:00 – 11:00 AM PT

Claude in Microsoft Foundry: control the cost, prove the value

Claude adoption in Microsoft Foundry is moving from pilots to production across entire organizations. Leaders want to know who's using Claude, what it costs, and how it's paying off. This technical session answers all three, starting with the choices on each Claude API call that lower cost, then showing how Microsoft Foundry and Claude work together to keep spend visible, predictable, and under your control.

Featured speakers

  • Amanda Wong

    Applied AI @ Anthropic

  • Aurora Santiago-Moore

    Director of Worldwide Business Strategy, Azure Digital & Application Innovation @ Microsoft

  • Alex Vieira

    Applied AI Global Black Belt at Microsoft

What you’ll learn

  • How to lower the cost of any Claude workload in Foundry by choosing the right model, setting effort, caching prompts, and trimming instructions.

  • How far your existing Azure controls take you for access, usage limits, and visibility.

  • Where the Claude apps Gateway fits alongside those controls, adding per-user identity, dollar caps, and team attribution for developer tools like Claude Code running on Foundry.

  • How to measure ROI by connecting spend to outcomes, such as cost per completed task for API workloads and commits and pull requests for developer teams.

Transform how your organization operates with Claude