On demand

Claude in Microsoft Foundry: Tool Integrations in Practice

A single well-crafted prompt only gets an agent so far. This session shows how to take agents further with tool integrations available for Claude in Microsoft Foundry hosted on Azure. We'll build workflows from scratch, covering the setup choices that matter most and how to get them right from the start.

Featured speakers

  • Amanda Wong

    Applied AI @ Anthropic

  • Haoran Cheng

    Product Manager @ Microsoft

What you’ll learn

  • How tool search, the MCP connector, web search, web fetch, and structured outputs work on Claude in Microsoft Foundry hosted on Azure and how to confirm yours is set up correctly

  • A build of an agent that uses tool search to pick the right tool, searches the web, pulls in a document, calls an external tool through the MCP connector, and returns a result shaped with structured outputs

  • How the MCP connector's scoping controls what data leaves your Azure environment, and the setup checks that get all five tools running correctly the first time

Transform how your organization operates with Claude