On demand

Claude in Microsoft Foundry: Tool Integrations in Practice

A single well-crafted prompt only gets an agent so far. This session shows how to take agents further with tool integrations available for Claude in Microsoft Foundry hosted on Azure. We'll build workflows from scratch, covering the setup choices that matter most and how to get them right from the start.

Pre-recorded event: This is a rebroadcast of our 3 September session. Anthropic team members will be in the chat live to answer your questions.

Featured speakers

  • Amanda Wong

    Applied AI @ Anthropic

  • Haoran Cheng

    Product Manager @ Microsoft

What you’ll learn

  • How tool search, the MCP connector, web search, web fetch, and structured outputs work on Claude in Microsoft Foundry hosted on Azure and how to confirm yours is set up correctly

  • A build of an agent that uses tool search to pick the right tool, searches the web, pulls in a document, calls an external tool through the MCP connector, and returns a result shaped with structured outputs

  • How the MCP connector's scoping controls what data leaves your Azure environment, and the setup checks that get all five tools running correctly the first time

Transform how your organization operates with Claude

Claude in Microsoft Foundry: Tool integrations in practice (APAC rebroadcast) | Claude by Anthropic