On demand

Claude in Microsoft Foundry: Tool Integrations in Practice

A single well-crafted prompt only gets an agent so far. This session shows how to take agents further with tool integrations available for Claude in Microsoft Foundry hosted on Azure. We'll build workflows from scratch, covering the setup choices that matter most and how to get them right from the start.

Pre-recorded event: This is a rebroadcast of our 3 September session. Anthropic team members will be in the chat live to answer your questions.

Featured speakers

  • Amanda Wong

    Applied AI @ Anthropic

  • Haoran Cheng

    Product Manager @ Microsoft

What you’ll learn

  • How tool search, the MCP connector, web search, web fetch, and structured outputs work on Claude in Microsoft Foundry hosted on Azure and how to confirm yours is set up correctly

  • A build of an agent that uses tool search to pick the right tool, searches the web, pulls in a document, calls an external tool through the MCP connector, and returns a result shaped with structured outputs

  • How the MCP connector's scoping controls what data leaves your Azure environment, and the setup checks that get all five tools running correctly the first time

Transform how your organization operates with Claude

Claude in Microsoft Foundry: Tool integrations in practice (EMEA rebroadcast) | Claude by Anthropic