On demand

Claude IT Setup for Nonprofits

A working session for the person who administers Claude at your nonprofit, whether that's an IT lead, Security, or the staffer who ended up with the admin login. We'll walk the full setup path in the order it should happen: sign-in and identity, data settings, features, launch, and bringing existing accounts into your organization. We'll show exactly where each control lives in the admin console. You'll leave with a checklist of every step, so your organization goes from "provisioned" to "configured and in use".

Featured speakers

  • Aarushi Karandikar

    Applied AI @ Anthropic

  • Steve Simon

    Member of Technical Staff @ Anthropic

What you’ll learn

  • The five phases of Claude setup in the order to run them: identity and sign-in, data settings, features, launch, and bringing existing accounts into your organization

  • Where each setting lives in the admin console, and which ones need a leadership decision before you change them

  • How to test and verify your setup before you invite the rest of the team, using a checklist that lists every step and its console path

Transform how your organization operates with Claude