On demand

Claude on Google Cloud: Monitoring and Securing Agents at Scale

Autonomous agents can now take actions across systems, make decisions without manual human review, and operate at scale. That creates real questions for security and IT teams: how do you enforce what an agent is allowed to do, and how do you trace and audit what it actually did. Join Anthropic and Google Cloud for a technical session on answering both in production — building Claude agents with Claude Agent SDK, applying guardrails at every tool call, and sending traces and audit events into Google Cloud Observability.

Featured speakers

  • Roy Arsan

    Applied AI, Anthropic

  • Ivan Nardini

    Developer Relations Engineer (AI/ML) at Google Cloud

What you’ll learn

  • How to give each agent a scoped identity and enforce per-agent and per-user policies with Agent Identity, Cloud IAM, and Agent Gateway

  • How Model Armor is designed to detect and block prompt injection, tool poisoning, and data leakage at runtime

  • How Anthropic's Agent SDK emits OpenTelemetry traces and audit events into Cloud Observability, and how its hooks and permission layers let you enforce policy on every tool call

Transform how your organization operates with Claude