On demand

Building with Advanced Agent Capabilities for Claude on Vertex AI

In this technical workshop, we’ll dive into capabilities that unlock advanced AI agents including multi-layered memory architectures that persist and learn across sessions, advanced reasoning patterns that enable multi-step planning and self-correction, and custom tool integrations for Claude on Vertex AI. You'll see how these capabilities work in practice as well as how to implement them in production.

Featured speakers

  • Ivan Nardini

    Developer Relations Engineer (AI/ML) at Google Cloud

  • Alex Notov

    Technical Enablement Lead at Anthropic

What you’ll learn

  • Maintain context across sessions and learn from past interactions

  • Help agents break down complex tasks, plan sequences of actions, and self-correct

  • Combine memory, reasoning, and custom tools into agent architectures

Transform how your organization operates with Claude