Dec 17, 2026 — 1:00 – 2:00 PM PT

Claude Rearview Roadmap Review: December 2026

Your rollout plan depends on knowing what’s changed and what matters the most. Claude ships across chat, Cowork, Claude Code and the Claude Platform every month, and release notes can’t tell you which changes matter for your org.

Join the Anthropic product team for a live look back at what shipped, including what each change means for your admins and users. One launch gets a full demo, with 15 minutes of open Q&A.

Featured speakers

  • Steph Soderborg

    Product Strategy & Operations @ Anthropic

What you’ll learn

  • Which recent launches are ready to turn on, and the admin settings that come with them

  • What changed across Claude apps, enterprise controls and the Claude Platform

  • How one launch works end to end, in a live demo

  • Where to find setup guides for everything we cover

Transform how your organization operates with Claude