Nov 19, 2026 — 1:00 – 2:00 PM PT

Claude Rearview Roadmap Review: November 2026

Your rollout plan depends on knowing what’s changed and what matters the most. Claude ships across chat, Cowork, Claude Code and the Claude Platform every month, and release notes can’t tell you which changes matter for your org.

Join the Anthropic product team for a live look back at what shipped, including what each change means for your admins and users. One launch gets a full demo, with 15 minutes of open Q&A.

Featured speakers

  • Steph Soderborg

    Product Strategy & Operations @ Anthropic

What you’ll learn

  • Which recent launches are ready to turn on, and the admin settings that come with them

  • What changed across Claude apps, enterprise controls and the Claude Platform

  • How one launch works end to end, in a live demo

  • Where to find setup guides for everything we cover

Transform how your organization operates with Claude