Oct 22, 2026 — 2:00 – 2:45 PM PT

Claude Rearview Roadmap Review: October 2026

Your rollout plan depends on knowing what’s changed and what matters the most. Claude ships across chat, Cowork, Claude Code and the Claude Platform every month, and release notes can’t tell you which changes matter for your org.

Join the Anthropic product team for a live look back at what shipped, including what each change means for your admins and users. One launch gets a full demo, with 15 minutes of open Q&A.

Featured speakers

  • Steph Soderborg

    Product Strategy & Operations @ Anthropic

  • Isaac Payne

    Enterprise & Solutions Marketing @ Anthropic

What you’ll learn

  • Which recent launches are ready to turn on, and the admin settings that come with them

  • What changed across Claude apps, enterprise controls and the Claude Platform

  • How one launch works end to end, in a live demo

  • Where to find setup guides for everything we cover

Transform how your organization operates with Claude