On demand

Claude Science AMA: How to accelerate scientific discovery

A scientist's work is scattered across dozens of disconnected tools, databases, and compute environments — every transition between them is where time and context are lost.

Claude Science is built to solve this toil as the AI workbench for every stage of scientific research. Join our product team for live demos and an open Q&A on how to accelerate scientific discovery.

Bonus: hear from one of our recent Claude Science hackathon winners on how she’s deploying agents into cancer research workflows and what she learned along the way.

Featured speakers

  • Alexander Tarashansky, PhD

    Claude Science Lead Engineer @ Anthropic

  • Faith Ogundimu, PhD Candidate

    Cancer Epigenomics Research @ RCSI, Claude Science Hackathon Winner

  • Araba Koomson

    Account Executive @ Anthropic

What you’ll learn

  • Why Anthropic built Claude Science, and what problems it solves for scientists

  • Live demos on how Claude accelerates scientific discovery

  • What it takes to get started with tutorials and best practices

Transform how your organization operates with Claude