Oct 15, 2026 — 10:00 – 10:45 AM PT

Claude Tag on-call: A new teammate in your incident channel

We open on an incident. An alert fires in a Slack channel and, without anyone typing a prompt, Claude reads the logs, repos and runbooks, posts a first read with likely causes, drafts the fix as a pull request, briefs a responder who joins late, and has a postmortem draft waiting. Then we rewind and show how it did each step: what it read, the short instruction that made it act on its own, where it followed the playbook and where it found its own path. That is how you learn what Claude Tag is: Claude in Slack as a teammate, with people approving every action. We finish by walking through setup from settings, so you can do the same on your own channel the next day.

What you’ll learn

  • What Claude Tag is and how it works inside a Slack channel

  • What it does when an alert lands, and how it gets from the alert to a pull request a person merges

  • How handoffs, incident summaries and postmortem drafts come out of the thread

  • How to set it up in one sitting, and what admins control

Transform how your organization operates with Claude