Multiple dates

Configuring Claude: Guidance for Enterprise Admins

Multiple sessions available. Choose your preferred date and time on the form.

You’ve signed up for Claude Enterprise! Now let’s get the right setup and ensure your users have everything they need on day one.

Join the Anthropic Customer Success team for a hands-on walkthrough of the settings that matter most when you first set up your org: SSO and SCIM, roles and permissions, connectors, skills and plugins, model defaults and data settings, and the per-product settings for the Claude app, Cowork and Claude Code. This session will be mostly demos and include dedicated time for live Q&A.

Featured speakers

  • Mark Dominguez

    Customer Success @ Anthropic

  • Shannon McNeil

    Customer Success @ Anthropic

What you’ll learn

  • Set up identity and access: connect SSO and SCIM, then use groups and custom roles to give each team the right access and tools.

  • Choose your org defaults: default model and model access, data retention, and the settings that matter most for solid governance.

  • Extend Claude’s abilities: which connectors, skills, and plugins to enable first, and what to configure in the Claude app, Cowork and Claude Code.

  • Avoid common mistakes: the setup issues admins hit most often and how to prevent them.

Transform how your organization operates with Claude