Dec 18, 2026 — 10:00 – 11:00 AM PT

Connectors: put Claude to work in the tools you use every day

Join Anthropic and our partner Andela for a 60-minute live session on connecting Claude to the email, calendar, files and chat you already use. If you copy and paste into Claude to give it context, this session is for you. You’ll see how connectors bring that context in and let Claude take action, watch live demos on everyday work, and leave with a first task to try this week. Live Q&A follows.

Featured speakers

  • Cory Hymel

    Head of Research, Andela

  • Ethan Abrams

    Customer Success, Anthropic

What you’ll learn

  • Why context matters. See the same request answered with and without access to your work, and why the difference changes what you can trust.

  • How to add a connector. Where to find connectors in Claude, how to add one, and how to choose what Claude can do on its own and what needs your approval.

  • How to ask for action. How to write a request that says what to do, where to do it and what you want to review first.

  • What it looks like on real work. Live demos, including finding the emails still waiting on your reply and turning a daily spreadsheet into a report. All demo data is fictional.

  • What to take home. A one-week challenge to put a connector to work on a task of your own.

Transform how your organization operates with Claude