Multiple dates

Controlling Cost and Maximizing Value: Guidance for Enterprise Admins

Multiple sessions available. Choose your preferred date and time on the form.

Join Anthropic for a practical session on Claude Enterprise cost controls and value realization. In 45 minutes we'll walk through a lightweight setup one admin can turn on the same day to keep spend visible and within the limits you set: model defaults, spend limits and threshold alerts, per-teammate spend visibility, natural language cost answers from Analytics Chat, and usage and cost reporting through the Analytics API.

Then we'll show how to attribute value, not just tokens, so you can tell the story to your leadership. We'll demo important settings throughout and speak to how to best think about deploying Claude across your organization.

Featured speakers

  • Mark Dominguez

    Customer Success @ Anthropic

  • Shannon McNeil

    Customer Success @ Anthropic

What you’ll learn

  • Understand what drives your bill: tokens used and the model doing the work.

  • Track and report: the analytics dashboard, Analytics Chat, letting members see their own spend, the spend report CSV export, the Analytics API for usage and cost data, and the Compliance API for audit logs.

  • Control: spend limits at the org, group and member level, threshold alerts for admins and members, model defaults and model access, and the Admin API for setting member limits at scale.

  • Prove the value: the Claude Code Value tab (beta) in the analytics dashboard, and a simple operating loop to run each quarter: set defaults, monitor, share results back, adjust.

Transform how your organization operates with Claude