On demand

Cooking with Claude: Building an SRE Incident Response Agent

Join Gagan Bhat from Anthropic's Applied AI team for a live session on how to build an SRE incident response agent with Claude Managed Agents

In this session, you'll wire it together end-to-end, live in the terminal. We’ll show how a webhook kicks off the agent with a single API call, how a Skill teaches it your team's runbook conventions, and how custom tools let it open a PR and gate that action behind a human's final call - all with full observability in the Console.

‍About Cooking with Claude

Cooking with Claude is a series of live sessions built on Claude Cookbook, a free, open library of practical guides and runnable examples for building with Claude. Each one is a complete, working build written by Anthropic's Applied AI team (and community contributors) to show you exactly how something is done, end to end, in code you can run and adapt. In our live sessions, the authors walk you through a build and answer your questions in real time.

What you’ll learn

  • Upload a Skill and attach it to a Claude Managed Agent

  • Mix the built-in toolset with custom tools your own application handles

  • Start a session from a webhook payload

  • Gate a destructive action behind human approval

  • Read the full session trace in the Console

Transform how your organization operates with Claude