On demand

Cowork for Nonprofits

Cowork is Claude you can hand off work to, not just chat with: you describe what you need, point it at the source material, and it returns a finished output. In this one-hour session we'll build a real nonprofit deliverable live, then put it on a schedule so next month's version is ready before anyone asks. Come with a report your team rebuilds every month, and leave knowing how Cowork can build it for you.

Featured speakers

  • Alex Lyons

    Customer Success — Beneficial Deployments @ Anthropic

  • Melissa Heinz

    Beneficial Deployments @ Anthropic

What you’ll learn

  • When to hand a job to Cowork instead of chatting with Claude, and the kinds of nonprofit work it's suited for

  • How to set up a job Cowork can finish on its own: which files to give it, how to describe the deliverable, and how to check its work

  • How to turn a one-time build into a recurring one with scheduled tasks, so board packets, funder updates, and monthly reports assemble themselves

Transform how your organization operates with Claude