On demand

Cowork Workshop: Foundations

Join Anthropic's Cowork team for a hands-on introduction to Cowork — the mode of Claude that goes beyond chat to delegate real, multi-step work. In one hour, we'll go from setup to a finished deliverable, show how to teach Claude the way your team works, and walk through the tools that let Cowork gather context from your existing tools, your browser, and your documents.

Featured speakers

  • Amelia Pedone

    Customer Success @ Anthropic

  • Matt Piccolella

    Product @ Anthropic

What you’ll learn

  • What Cowork is and how to hand it your first task: installing the desktop app, pointing Claude at a working folder, connecting your tools, and delegating a piece of work end-to-end.

  • Teach Cowork how your team works: global instructions, projects, skills, and plugins that encode your processes so Claude runs them the way you would.

  • Use Cowork wherever your work lives: Claude in Chrome for web apps and dashboards, and Claude for M365 for in-document editing across Word, Excel, PowerPoint, and Outlook.

Transform how your organization operates with Claude

Cowork workshop: Foundations | Claude by Anthropic