Multiple dates

Cyber at the Frontier, Level 1: Defend at the Speed of AI

Attackers now run AI agents. Learn to defend at the same speed.

The time from a public patch to a working attack has dropped from weeks to hours. In this free 90-minute virtual workshop from Anthropic, built for security individual contributors and leaders, you'll see what changed and then get hands-on with Claude for defense: map what you run, build a threat model, take one flaw from scan to a draft fix with the Claude Security plugin, and leave with a plan for the first hour of an incident.

What you'll do

  • See what changed: how attackers use AI agents today, why the patch window is now hours, and what AI can and can't do for defenders
  • Know what you have: build a systems inventory with Claude, including what each system runs and who owns it
  • Threat model first: have Claude interview you and draft a short threat model that tells you which findings matter
  • Find and fix: walk through the Claude Security plugin in a guided browser simulation, read its checked findings and review a draft fix that a person approves
  • Plan your first hour: build a first-hour incident response plan with clear owners

Who should attend:

  • Security individual contributors and leaders, from engineers and analysts to managers, directors and VPs, across application security, security operations, cloud and infrastructure security, IT, and risk and compliance
  • Engineering leaders who own the security of their code
  • You're new to using AI for security work, or you've only used it to read reports and sort alerts

What you’ll learn

By attending, you’ll leave with:

  • A systems inventory and a threat model, started

  • A first-hour incident response plan

  • A guided walkthrough of the Claude Security plugin, and a link to point it at one repo of your own (needs Claude Code and paid access)

  • Your 30-day next steps and the three numbers to track: time from finding to a fix running in production, people-minutes per fix, and findings closed with proof

Transform how your organization operates with Claude