On demand

Transform Legacy Systems into Strategic Assets: Code Modernization with AI

Join Anthropic and Deloitte for a webinar on how leading enterprises are using agentic AI to accelerate modernization initiatives—from legacy COBOL migrations to microservices transformations.

Discover how enterprises are using Claude Code and tested AI driven software development life cycle frameworks to achieve modernization outcomes in weeks, not years, while preserving critical business logic and reducing risk.

Featured speakers

  • Siva Muthu

    Engineering Market Offering Leader @ Deloitte Consulting LLP

  • Phuong LeCong

    Senior Engineering Leader @ Deloitte Consulting LLP

  • Kia Amiri

    Product Lead @ Anthropic

  • Mahima Rupakula

    Applied AI, Hardware Design @ Anthropic

  • Saqib Mustafa

    Head of Partner Marketing @ Anthropic

What you’ll learn

  • Real-World Modernization Strategies: Tested frameworks for decommissioning legacy mainframe batch jobs with serverless functions

  • The Business Case for Modernization: Quantifying the cost of technical debt on developer productivity.

  • Implementation Guidance: Building a phased approach from pilot to enterprise-wide transformation

  • Live Technical Demonstrations: See Claude Code analyze legacy codebases and extract hidden dependencies.

Transform how your organization operates with Claude