On demand

Deploying Claude Cowork across the Enterprise — with PayPal

Rolling Claude Cowork out to a handful of early adopters is one thing. Rolling it out to an entire organization is another.

This session is for the people who own that rollout. Claude Cowork is now generally available, and the Claude desktop app gives you one deployment that covers the whole org: Cowork for knowledge work, Code for engineering. We’ll walk through new enterprise features — role-based access controls to scope who gets what by group, group-level spend caps for predictable costs, usage analytics and OpenTelemetry support for monitoring, and granular admin controls over connectors and tools. You’ll also hear from PayPal on how they’re rolling Cowork out across their teams — what's working, what they're watching, and how these controls have shaped their deployment plan.

Featured speakers

  • Jarred Keneally

    Senior Director of Product Management, AI Technology @ PayPal

  • John Lopus

    Applied AI @ Anthropic

  • Amber Yin

    Customer Success @ Anthropic

What you’ll learn

  • Role-based access controls in practice — creating groups, assigning custom roles, and scoping which capabilities each team can use: Cowork, Code, web search, connectors, and more.

  • Group-level spend caps that give you predictable per-team costs without limiting individual productivity.

  • Monitoring & admin controls — usage analytics in the admin dashboard and Analytics API, expanded OpenTelemetry support, and granular connector permissions.

  • A phased rollout plan that's worked for other enterprise teams

Transform how your organization operates with Claude