On demand

Deploying multi-agent systems using MCP and A2A with Claude on Vertex AI

Explore how to build and connect AI agents that collaborate together to create high-performing, multi-agent systems. This webinar, presented by Anthropic and Google Cloud, will dive deep into the practical implementation of multi-agent systems using Model Context Protocol (MCP) and Agent-to Agent protocol (A2A) with Claude on Vertex AI. Through live demonstrations and real-world examples, we'll showcase how these standards enable tool integration, context sharing, task delegation, and more between agents.

Featured speakers

  • Ivan Nardini

    Developer Relations Engineer (AI/ML) at Google Cloud

  • Alex Notov

    Technical Enablement Lead at Anthropic

What you’ll learn

  • How MCP and A2A complement each other

  • How to deploy an MCP server on Google Cloud

  • How to start building servers and clients from scratch for these standards

  • How to use advanced implementation patterns for production development

Transform how your organization operates with Claude