Oct 13, 2026 — 10:00 – 11:00 AM PT

DRI-ing Your Career

Your career is yours. It always was - but when the market was hot, it didn't seem like you needed to think about it. Now you do. This session is about being the DRI, Directly Responsible Individual, for your own career: the power you actually have to shape it, how to build yourself when no one's offering to, and getting coachable enough to grow from the hard moments. This topic is personal, so there are no clear answers - we'll give you some structures and prompts to help you figure out what makes sense for you.

This session is a part of the Guest Lecture: Leadership in Engineering series. Views expressed are the speakers' own, not Anthropic's.

Featured speakers

  • Jean Hsu

    VPE @ Circuit & Chisel

  • Cate Huston

    Fractional CTO @ Twill

What you’ll learn

  • Set a career goal that's genuinely in your control (a "proximate objective") and start planning it with a simple framework.

  • Get more out of feedback: tell what to act on from what to set aside.

  • Spot the signals that it's time to move on.

Transform how your organization operates with Claude