Dec 3, 2026 — 11:20 – 11:50 AM PT

Engineers, agents, and Black Friday: what Shopify learned at peak

Every Black Friday, millions of merchants run their biggest weekend on Shopify. This year, AI agents shop alongside their customers. Shopify’s engineers spent nine months getting the platform ready, with help from their own agents that review deploys and suggest load tests. Farhan Thawar, VP and Head of Engineering, shares what the weekend showed about Shopify’s systems, people, and agents.

Part of the Guest Lecture Series on Engineering Leadership. The speaker's views are their own and don't represent Anthropic.

Featured speakers

  • Farhan Thawar

    Head of Engineering, Shopify

What you’ll learn

  • How to break your systems on purpose, months before your customers can

  • How to keep engineers and agents merging through a deploy freeze without putting the peak at risk

  • How to test an AI tool against your team’s past decisions before you trust it with new ones

  • Where agents earned their place in peak preparation, and where a person still has to make the call

Transform how your organization operates with Claude