On demand

Enterprise Readiness: A CISO's Guide to Deploying Claude

The best security teams don't block AI. They lead the rollout, with full visibility into who uses it, what data it touches, and what agents can do.

Anthropic's Dor Fledel and Belinda Neal will walk through what a successful enterprise rollout looks like, whether you're standing up Claude Enterprise for the first time or expanding from chat into Claude Code and agentic workflows.

We’ll cover choosing between direct and cloud-provider deployment, the controls that apply (including what's new), how to secure agentic work on a user's machine, and why the strongest rollouts start with your innovators.

Featured speakers

  • Dor Fledel

    Product @ Anthropic

  • Belinda Neal

    Managing Director for Financial Services @ Anthropic

  • Isaac Payne

    Enterprise & Solutions Marketing @ Anthropic

What you’ll learn

  • How to choose a deployment model. The trade-offs between using Claude directly from Anthropic and using it through your cloud provider, and how each affects data handling, identity, and which controls you own.

  • The control families that matter, and what's new. Identity and access, data governance, audit logging, and admin policy in Claude Enterprise, plus how the security tools you already run can plug in.

  • How successful rollouts scale. Why the strongest programs run a scoped beta with internal early adopters, and how to move from chat to Claude Code without losing visibility.

Transform how your organization operates with Claude