On demand

Enterprise Transformation with Claude on AWS: Paths to Production

There's no single path to running Claude on AWS. What you build depends on what your compliance team needs, what your engineers are already using, and how many people across your company need access. This webinar walks through the multiple ways to get there.

  • Build on Claude Platform on AWS: Access the full Anthropic API, with AWS handling billing and sign-in. Built for teams that want frontier developer features from day one.
  • Build on Claude on Amazon Bedrock: Claude served by AWS, so AWS stays the sole data processor, which matters for regulated industries, strict data residency, and VPC-isolated workloads.
  • Roll out Claude Enterprise in AWS Marketplace: The full product with SSO, admin controls, and native integrations with seat and usage billed through AWS.
  • Deploy Claude Desktop on Amazon Bedrock: The desktop app pointed at your own Bedrock, so prompts and outputs stay inside your AWS boundary.

Pre-recorded event: This is a rebroadcast of our 16 September session. Anthropic team members will be in the chat live to answer your questions.

Featured speakers

  • Jamal Arif

    Member of Technical Staff @ Anthropic

  • Ayan Ray

    Worldwide Tech Lead for Anthropic Partnership @ AWS

What you’ll learn

  • Which path fits which workload and why most enterprises end up running more than one

  • What Claude Code looks like live on each path

  • How real customers chose, what they were solving, and what shipped

Transform how your organization operates with Claude

Enterprise transformation with Claude on AWS: Paths to production (APAC rebroadcast) | Claude by Anthropic