On demand

Enterprise Transformation with Claude on AWS: Paths to Production

There's no single path to running Claude on AWS. What you build depends on what your compliance team needs, what your engineers are already using, and how many people across your company need access. This webinar walks through the multiple ways to get there.

  • Build on Claude Platform on AWS: Access the full Anthropic API, with AWS handling billing and sign-in. Built for teams that want frontier developer features from day one.
  • Build on Claude on Amazon Bedrock: Claude served by AWS, so AWS stays the sole data processor, which matters for regulated industries, strict data residency, and VPC-isolated workloads.
  • Roll out Claude Enterprise in AWS Marketplace: The full product with SSO, admin controls, and native integrations with seat and usage billed through AWS.
  • Deploy Claude Desktop on Amazon Bedrock: The desktop app pointed at your own Bedrock, so prompts and outputs stay inside your AWS boundary.

Featured speakers

  • Jamal Arif

    Member of Technical Staff @ Anthropic

  • Scott Munson

    Member of Technical Staff @ Anthropic

  • Ayan Ray

    Worldwide Tech Lead for Anthropic Partnership @ AWS

What you’ll learn

  • Which path fits which workload and why most enterprises end up running more than one

  • What Claude Code looks like live on each path

  • How real customers chose, what they were solving, and what shipped

Transform how your organization operates with Claude