On demand

From Claude Code to an AI-native SDLC

Your engineers already use Claude Code, but faster code still waits on review queues, change boards and release windows. In this session, Anthropic's Applied AI team shares the path we follow with enterprise engineering organizations, from first use of Claude Code to an AI-native process running in your own environment, under your own controls.

Featured speakers

  • Louis Claxton

    Forward Deployed Engineer, Anthropic

  • Reshmi Krishna

    Applied AI Leader, Anthropic

What you’ll learn

  • How to rate each stage of your lifecycle separately, without chasing a single maturity score

  • How to find your real bottleneck by mapping one change from idea to production

  • How to take a baseline that pairs every speed measure with a quality measure

  • How to run one real feature through the new process in a hands-on workshop

Transform how your organization operates with Claude