On demand

The Future of AI at Work: Introducing Cowork

Chat changed how we get answers. Claude Code transformed how developers build software. Now, Cowork brings that same execution power to everyone.

Join Boris Cherny and Mikaela Grace from Anthropic for a look at the future of AI at work—where Claude doesn't just answer questions, but actually does the work alongside you. See live demos of multi-step workflows, learn what "agentic AI” really means in practice, and discover how your team can put this technology to use today.

Featured speakers

  • Boris Cherny

    Head of Claude Code @ Anthropic

  • Mikaela Grace

    Applied AI, Anthropic

What you’ll learn

  • The Chat → Code → Cowork evolution — Why Cowork exists and what problem it solves

  • What agentic AI actually looks like — The difference between asking questions and getting work done

  • Tangible use cases — Live demos of real workflows including research synthesis, document creation, and data extraction

  • How to get started — Practical guidance for admins and teams on rolling out Cowork

Transform how your organization operates with Claude