On demand

Building the future of AI coding with MCP in VS Code and Claude

Discover how VS Code's full MCP implementation unlocks powerful AI coding workflows with Claude. This technical deep dive covers the MCP ecosystem, building effective MCP servers, and live demonstrations of GitHub Copilot's agent mode powered by Claude.

Featured speakers

  • Theo Chu

    Product Manager, MCP at Anthropic

  • Harald Kirschner

    Principal Product Manager at Microsoft

  • Burke Holland

    Principle Developer Advocate at Microsoft

What you’ll learn

  • The MCP ecosystem, its enterprise applications, and what’s new

  • How to build and use MCP servers effectively

  • Live demo of GitHub Copilot agent mode with Claude and MCP integrations

  • Advanced MCP features beyond tools: resources, prompts, and more

Transform how your organization operates with Claude