On demand

Getting Started with Claude Design

You don't need to be a designer to build a polished, on-brand deck, one-pager or prototype. If you have Claude Enterprise, you already have Claude Design. Most teams just don't know when to use it, or they haven't done the one setup step that makes every output follow their company's brand guidelines. This session covers both, so you can ace your next deliverable.

Featured speakers

  • Dan Gearhardt

    VP of Transformation @ SimpliSafe

  • Katie Hill

    Product Marketing @ Anthropic

What you’ll learn

  • When to use Claude Design. Where it beats a general chat tool for decks, one-pagers, social graphics, and mockups, and where it doesn't.

  • How to import your design system. The one setup step that keeps every deck, doc, and graphic on brand, with no designer in the loop.

  • How to go from brief to final export. A live workflow from outline to PowerPoint, Google Slides, or your tool of choice.

Transform how your organization operates with Claude