Dec 17, 2026 — 5:00 – 6:00 PM PT

Back to Individual Contributor (IC)

Engineering leadership is commonly equated with managing people, and a bigger team is often seen as progress. Earlier this year, Ryan Law took a less common route, moving from Head of Engineering at Grab back to an IC role. It was not his first switch between the two tracks. In this session, he shares how he decided IC was right for this stage of his career, and what he's still learning about leading as an IC while AI agents fundamentally change how software gets built. You'll leave with a picture of what being a senior IC looks like in the AI era, and some perspective to help you think through your own path.

Part of the Guest Lecture Series on Engineering Leadership. The speaker's views are their own and don't represent Anthropic.

Featured speakers

  • Ryan Law

    Senior Principal Software Engineer, Grab

What you’ll learn

  • Decide whether a move between IC and manager fits where you are now, in either direction, with lessons from someone who has switched more than once.

  • See how AI agents let a senior IC scale their judgment through agents instead of headcount and how that changes the dynamic between ICs and managers.

  • Learn what good engineering leadership looks like when code is cheap: what to measure, how to review and how to influence without a team under you.

Transform how your organization operates with Claude