On demand

How Anthropic and Asana transform work at scale with AI agents

Discover how to transform work with Claude-powered AI agents at scale. Tony Chang, AI Studio Product Lead at Asana, will share their real-world journey from early AI experimentation to production-ready AI systems. Then Janak Sevak, Applied AI at Anthropic, will reveal patterns from numerous customer implementations. Learn how AI agents address core enterprise use cases and get actionable guidance on where to start. The session concludes with a live Q&A where you can ask both speakers your questions about implementing AI agents at scale.

Featured speakers

  • Tony Chang

    AI Studio Product Lead, Asana

  • Janak Sevak

    Applied AI @ Anthropic

What you’ll learn

  • From experimentation to scale - Asana's evolution from early AI prototypes to AI Studio success with agentic workflows

  • Core value over feature chasing - Why focusing on core use case value beats "AI for AI's sake"

  • Agent architecture in practice - Design patterns that work, such as orchestrator-worker models, and when to use each approach

  • Enterprise deployment realities - Infrastructure resilience, compliance pathways, and scaling considerations for global organizations

Transform how your organization operates with Claude