Jan 20, 2027 — 11:00 AM – 12:00 PM PT

How Anthropic secures its agents

Giving an agent real access means planning for three things: overreach, hijacking and misuse. Human approval alone won't catch all of them, so Anthropic starts from a harder assumption: any single layer can fail.

Join John Lopus and Liam Plambeck for a look at how we put that assumption into practice, in our products and in our own engineering, where Claude writes most of the code we merge. We'll walk through the three layers we stack: the model and its safeguards, the controls you run, and monitoring. Then we'll turn it into concrete steps you can apply to your own agents.

What you’ll learn

  • Contain the blast radius: use sandboxes, egress allowlists, and single-purpose agent identities to limit what an agent can do, whatever it's told.

  • Review at agent speed: tier code by risk, run narrow and independent review agents, and save human review for what matters most.

  • Earn trust in automation: pilot new reviewers in shadow mode, red-team them, and sample their approvals.

  • See what your agents do: send every agent action to your SIEM and treat unusual behavior as insider risk.

Transform how your organization operates with Claude