On demand

How Anthropic works with Claude Tag in Slack

Anthropic has run on @Claude in Slack for the past year. It now opens roughly 65% of our pull requests and sits in channels across engineering, GTM, support, and data science. In this session, the people who built and use Claude Tag show exactly how they work with it: the channels it lives in, the prompts they use.

Featured speakers

  • Cat Wu

    Head of Product, Claude Code @ Anthropic

  • Alexander Bricken

    Member of Technical Staff @ Anthropic

What you’ll learn

  • How Claude Tag works in practice: a live demo of tagging in a thread, ambient triage, and long-running tasks that hand back when done

  • Channels and workflows Anthropic teams use every day across eng, data science, and GTM

  • What Claude can and can't see: a deep-dive into permissions and the agent-identity model

Transform how your organization operates with Claude