On demand

How Anthropic's marketing team uses Claude Cowork

Austin Lau from Anthropic's growth team will share how he decides what belongs in Cowork versus chat, then demo three of the workflows he runs every week in Cowork: a morning briefing, a Google Ads search term audit, and a live reporting dashboard.

Featured speakers

  • Austin Lau

    Growth Marketing @ Anthropic

  • Emily Holman

    Product Marketing, Anthropic

What you’ll learn

  • A scheduled morning briefing that pulls from Slack, Gmail, and your ad platforms overnight so the day's priorities are waiting when you sit down.

  • A search term workflow that mines your Google Ads account, flags negatives with reasoning, and waits for your approval before changing anything.

  • A live dashboard your team opens instead of re-pulling numbers, with drill-downs by channel.

  • Practical answers on connectors, scheduling, and getting workflows like these running on your own accounts.

Transform how your organization operates with Claude