On demand

How Anthropic’s sales team run their week with Cowork

Two members of Anthropic's sales team, Travis Bryant, Head of US Mid-Market GTM, and Brittney Tong, Growth Account Executive, will show some of the Claude Cowork workflows they use every week. You'll see a daily briefing that assembles your data before your first meeting, a Friday forecast pulled from Salesforce and BigQuery in the format leadership already expects, and an overnight workflow that scored 4,000 accounts so AEs knew where to focus.

Featured speakers

  • Travis Bryant

    Head of US Mid-Market GTM @ Anthropic

  • Brittney Tong

    Growth GTM @ Anthropic

What you’ll learn

  • How to set Cowork up for sales — the connectors, context, and skills you wire up so Claude knows your pipeline, your accounts, and the report formats your leadership expects.

  • Three workflows to take back your week — a daily prep stack, a Friday forecast pulled from Salesforce and BigQuery, and an overnight account-scoring routine that ships an interactive dashboard your reps prospect from.

  • How to stay in control — plain-language prompts and human approval on every send, with Salesforce and your data warehouse still the system of record.

Transform how your organization operates with Claude