On demand

How Cursor is pioneering new coding frontiers with Claude Opus 4

Hear how Cursor is transforming software development with their AI code editor powered by frontier models like Claude Opus 4. This technical deep dive covers how Cursor optimizes Claude’s performance, best practices for building AI agents, live demos, and expert insights on getting the most from Claude Opus 4.

Featured speakers

  • Dianne Penn

    Head of Product Management (Research) at Anthropic

  • David Hershey

    Member of Technical Staff at Anthropic

  • Aman Sanger

    Co-Founder, CTO at Cursor

What you’ll learn

  • How to get the most from Claude Opus 4

  • Live demonstrations of advanced planning & coding in Cursor with Opus 4

  • Technical strategies for optimizing performance

  • Best practices on prompt engineering for coding

Transform how your organization operates with Claude