On demand

How finance teams use Claude Cowork

Watch Claude take on the finance work that eats up your close and your quarter. We'll show how FP&A and controllership teams (including Anthropic’s own finance team!) are using Claude Cowork across forecasting, variance, close, and consolidations — and answer your questions on what it looks like to actually roll it out.

Featured speakers

  • Lisa To

    Head of Finance Systems and Transformation Office @ Anthropic

  • Tim Ross

    Finance AI Product Lead @ Anthropic

What you’ll learn

  • A hands-on demo of Cowork working through real finance artifacts — rolling forecast updates, variance commentary, flux analysis, and board-packet assembly

  • Where Cowork fits in a finance workflow: handling first-pass narrative and supporting schedules so your team's time goes to the judgment calls that actually need a human

  • How Anthropic’s own finance team uses Cowork

  • Practical answers on data handling, controls, audit trail, and the rollout questions your IT team and Controller are going to raise

Transform how your organization operates with Claude

How finance teams use Claude Cowork | Claude by Anthropic