On demand

How legal teams can get started with Claude

In 45 minutes, Robert Mahari will show you how Claude supports legal work, from contract review to research and drafting. See how ready-to-use artifacts get your team started quickly, and how Claude works in the tools your teams already use like Word and Outlook. Bring your questions for live Q&A.

Featured speakers

  • Robert Mahari

    Head of Claude for Legal, Anthropic

What you’ll learn

What does this section look like?

  • Where Claude fits in legal work – See Claude take the first pass on a contract review, research and drafting, working from systems your teams already use.

  • Start from a ready-made legal artifact – Open an interactive tool built for a specific task, like playbook review or a citation check. Try the built-in example, then add your own documents and share it with colleagues.

  • How Claude works in Word and Outlook – Review counterparty paper with tracked changes in Word, then draft the reply in Outlook.

Testing this as a sivual on the page

Transform how your organization operates with Claude