On demand

How legal teams put Claude to work

Over the last few months, in-house legal teams and firms have put Claude Cowork to work on the documents that eat the week — contract review, redlining, extraction, drafting. What's emerged is a clearer picture of what AI adoption actually looks like in legal: where it sticks, where it stalls, and what separates the teams getting real leverage from the ones still piloting.

This session zooms out from the day-to-day.

We'll look at what's changed recently — new customer results, what leading firms and in-house teams are building next, and how the legal tech ecosystem is evolving around frontier AI.

Featured speakers

  • Mark Pike

    Legal Counsel @ Anthropic

  • Harry Liu

    Applied AI @ Anthropic

What you’ll learn

  • A clearer view of what "good" looks like for legal AI adoption today, with examples from firms and in-house teams getting real leverage

  • A sense of where the workflow expands next — beyond contract review into research, eDiscovery, matter management, and more

  • Perspective on how to plan for the next 12 months, whether you're a GC, legal ops leader, or building in legal tech.

Transform how your organization operates with Claude