Nov 18, 2026 — 12:00 – 1:00 PM PT

How the Claude Code team does code review

When agents write the code, pull requests pile up faster than anyone can read them.

In this session, Morgan Westlee Lunt, PM on Claude Code, walks through how Anthropic cut its revert rate by more than 40% even as merged pull requests more than doubled, with most of the reading moved to machines and human attention focused where the risk is.

We’ll cover each layer of the review process, where humans stay in the loop, and how to adopt these practices on your team.

Featured speakers

  • Morgan Lunt

    Claude Code @ Anthropic

What you’ll learn

  • How to verify work before a pull request exists, with checks Claude can run and a fresh-context review of the diff

  • How to tune AI code review with CLAUDE.md and REVIEW.md so findings stay accurate and review rounds converge

  • How to scale human approval by risk, with tiers set by the change rather than the author

  • How to turn past incidents and reverts into an eval that improves your reviewer over time

  • How to measure human review time, with revert and incident rates as the guardrail

Transform how your organization operates with Claude