On demand

How to control costs and show ROI for Claude Code on Google Cloud

Teams running Claude Code at scale eventually get the same two questions. What is this costing us, and are the results worth the investment? This technical webinar shows you how to answer both. We'll configure the Claude apps gateway on Google Cloud to govern spend and access, then show you how to turn the data it produces into a business case that holds up under scrutiny.

Featured speakers

  • Roy Arsan

    Applied AI, Anthropic

  • Ivan Nardini

    Developer Relations Engineer (AI/ML) at Google Cloud

What you’ll learn

  • Showing the return on your Claude Code on Google Cloud investment, connecting usage data to productivity signals like commits, pull requests, and cost per commit.

  • Measuring AI adoption across your organization, including active developers, session counts, and how teams are using skills and plugins.

  • Best practices for controlling AI costs, including spend caps by user, team, and organization, and model access rules enforced centrally.

  • Keeping cost and access data accurate at the infrastructure level, so the numbers you're reporting reflect what's happening across every developer's session.

Transform how your organization operates with Claude