On demand

How to control costs and show ROI for Claude Code on Google Cloud

Teams running Claude Code at scale eventually get the same two questions. What is this costing us, and are the results worth the investment? This technical webinar shows you how to answer both. We'll configure the Claude apps gateway on Google Cloud to govern spend and access, then show you how to turn the data it produces into a business case that holds up under scrutiny.

Pre-recorded event: This is a rebroadcast of our 1 September session. Anthropic team members will be in the chat live to answer your questions.

Featured speakers

  • Roy Arsan

    Applied AI, Anthropic

  • Ivan Nardini

    Developer Relations Engineer (AI/ML) at Google Cloud

What you’ll learn

  • Showing the return on your Claude Code on Google Cloud investment, connecting usage data to productivity signals like commits, pull requests, and cost per commit.

  • Measuring AI adoption across your organization, including active developers, session counts, and how teams are using skills and plugins.

  • Best practices for controlling AI costs, including spend caps by user, team, and organization, and model access rules enforced centrally.

  • Keeping cost and access data accurate at the infrastructure level, so the numbers you're reporting reflect what's happening across every developer's session.

Transform how your organization operates with Claude