On demand

How to Roadmap with Decisions Rather Than Dates

Many of the "best practices" of engineering leadership have been built around managing dates, timelines and priorities. However, as AI harnesses have improved over the past two years, it's increasingly possible to lead in a new way: running a roadmap that is constrained by decisions rather than dates. In this session, we'll discuss how to move towards operating in a decision-constrained engineering organization.

This session is a part of the Guest Lecture: Leadership in Engineering series. Views expressed are the speakers' own, not Anthropic's.

Featured speakers

  • Will Larson

    CTO @ Imprint

What you’ll learn

  • How to empower small teams by reducing handoffs with AI discovery

  • Minimizing cross-functional approval gates with clear automatable interfaces, such as Linear issues being resolved automatically by an internal harness

  • Eliminating most open decisions through rapid prototyping and feature flagging

  • Escalating quickly where the above tools don't suffice

Transform how your organization operates with Claude