On demand

Inside Claude for Financial Advisors

Most advisors spend more of their week getting ready for client meetings and following up on them than sitting with clients. One client review can mean pulling from the CRM, the custodian, portfolio reporting, the financial plan and last meeting’s notes, then logging every follow-up by hand.

Claude for Financial Advisors connects Claude to the tools your firm already runs on, with ready-made workflows for meeting prep, follow-ups, CRM updates and compliance checks. Claude does the heavy lifting. You give the advice. Join us for a walkthrough of how it works and how to get your firm started, including a one-time usage credit for advisory firms that set up a new Claude Enterprise plan by September 30.

Featured speakers

  • Belinda Neal

    Managing Director for Financial Services @ Anthropic

  • Peter Nolan

    Head of Asset & Wealth Management @ Anthropic

  • Drew Parker

    Financial Services Lead @ Anthropic

What you’ll learn

  • How Claude pulls from your CRM, custodian, portfolio reporting and meeting notes to prep a client review

  • How follow-ups, CRM updates and compliance checks get drafted for you to review and approve

  • Which of your firm’s tools connect today, and how guided setup gets your team up and running

  • The controls regulated firms need: advisor approval on every action, audit trails, and no training on your clients’ data

Transform how your organization operates with Claude