Oct 14, 2026 — 9:00 – 10:00 AM PT

Inside the Cyber Verification Program: Tiers, Migration, and Best Practices

The Cyber Verification Program gives verified security teams fewer blocks on legitimate security work, like incident response, malware analysis, and detection engineering. It now includes every Claude model class, including Claude Mythos, through three tiers: Defense Access, Red Team Access, and Specialized Access.


Join the team behind the program for a live walkthrough. You’ll see how verification works, how we place your organization in a tier, and what work each tier covers. We’ll also go through what this means for current members, including terms, migration, and how to set up access safely across your team.

What you’ll learn

  • How to get verified for the access type best suited for your security work

  • Use cases included through the CVP on Claude Mythos 5.1, Claude Opus 5.5, and how your admins can apply access

  • Recommended practices from our Applied AI team

  • What existing Glasswing and CVP members need to know about terms, migration and data retention

Transform how your organization operates with Claude