On demand

Mastering Async Agents: Production Insights from Cognition Labs

Join Cognition and Anthropic for an exclusive technical deep dive into async agents. Learn how Cognition, the makers of the AI Software Engineer, Devin, use Claude to deploy agents that work independently on complex tasks, enabling new workflows where developers become supervisors rather than hands-on coders. This session goes beyond theory to show real implementations, architectural decisions, and practical learnings from building production async agent systems.

Featured speakers

  • Jeremy Hadfield

    Applied AI @ Anthropic

  • Walden Yan

    Co-founder at Cognition

What you’ll learn

  • Async agent workflows - Learn different modes of using async agents and when to apply each approach

  • Technical architecture insights - Behind-the-scenes look at integrating Claude 4 for reliable async operations

  • Practical implementation guidance - Real demos showing task definition, collaboration patterns, and monitoring

  • Usage patterns and best practices - Lessons learned from production deployments

Transform how your organization operates with Claude