Oct 13, 2026 — 12:00 – 12:45 PM PT

Measuring AI Fluency at Your Organization

You've rolled out AI and leadership wants to know if it's working - but seat counts and logins don't tell you whether your people are actually getting good at it.

Join Anthropic's Kristen Swanson for a practical look at how to measure AI Fluency across your organization: what to look at beyond usage, how to collect it without a huge lift, and what good looks like.

Featured speakers

  • Kristen Swanson

    Head of AI Fluency @ Anthropic

  • Shannon McNeil

    Customer Success @ Anthropic

  • Brittney Pelfrey

    Customer Success @ Anthropic

What you’ll learn

  • What AI Fluency is and why usage numbers alone don't capture it

  • A simple framework for measuring it - mindsets, access, and task success

  • Lightweight ways to start collecting this in your own environment

  • How to turn what you find into an enablement plan

Transform how your organization operates with Claude