Dec 17, 2026 — 11:00 AM – 12:00 PM PT

Meet Claude Duet: Your Proactive Agent for Work

Work has a new rhythm. Meet Claude Duet, an app for busy professionals where Claude comes to you first as a proactive agent. In this live session, the team that built it shows how Claude knows what needs you and keeps work moving without constant prompting.

You’ll see the latest capabilities we’ve added since the research preview, powered by our best models for knowledge work. We’ll also walk through how to use Claude Duet alongside other Claude products, then wrap up with live Q&A.

This session is for anyone with a lot on their plate who wants to make room for their best work. No technical background needed.

Featured speakers

  • Karan Ahuja

    Head of Product, Claude Duet, Anthropic

  • Gabe Mulley

    Member of Technical Staff, Anthropic

  • Nicole Zhang

    Product Marketing, Anthropic

What you’ll learn

  • What a proactive agent is, and how Claude Duet differs from the Claude app

  • What a day with Claude Duet looks like, from the morning brief and Tasks tab to one continuous message thread

  • How it's evolved since the research preview: better follow-through, smarter check-ins and suggested tasks, and deeper integration across Claude products

  • How you stay in control with decision cards, standing rules, and browser handoff

Transform how your organization operates with Claude