On demand

Modernizing Legacy Code with Claude Code

Most modernization programs stall before the new system ships. Legacy code is poorly documented, the people who wrote it have moved on, and just understanding what it does can cost more than rewriting it.

Agents change that. Join Anthropic's Applied AI and Claude Code teams for live demos of Claude Code modernizing real codebases, including a COBOL-to-Java migration and a roughly 500,000-line Java 8 to 17 upgrade. We'll go inside the code modernization plugin, share lessons from enterprise modernization programs, and show you how to get started on your own code.

Featured speakers

  • Belinda Neal

    Managing Director for Financial Services @ Anthropic

  • Harsh Patel

    Applied AI @ Anthropic

  • Morgan Lunt

    Claude Code @ Anthropic

What you’ll learn

  • Why modernization programs fail, and what changes when agents do the work

  • How the code modernization plugin works, and how to install it and run it on your own codebase

  • Lessons from real-world modernization programs, including in regulated industries

Transform how your organization operates with Claude