On demand

Transforming the world's largest sovereign wealth fund with Agentic AI: NBIM’s journey with Anthropic and AWS

Discover how Norges Bank Investment Management (NBIM), manager of the world's largest sovereign wealth fund valued at ~$1.8 trillion, is pioneering the use of Agentic AI to transform their operations. In this exclusive webinar, NBIM will share their firsthand experience of successfully deploying AI and measuring its impact, alongside technical insights from Anthropic and AWS. Learn directly from NBIM's journey, explore market trends shaping the future of AI in financial services, and see live demonstrations of the technologies driving this transformation.

Featured speakers

  • Stian Kirkeberg

    Head of ML and AI at NBIM

  • Regina Jarstein

    Head of Service Provider Management at NBIM

  • Ruben Falk

    Head of Generative AI and ML (Capital Markets) at AWS

  • Jonathan Pelosi

    Head of Financial Services & Insurance at Anthropic

  • Tanveer Mittal

    Applied AI at Anthropic

What you’ll learn

  • Real-world customer story featuring NBIM, which manages the world's largest sovereign fund valued at $1.8 trillion

  • What Anthropic and AWS are seeing in FSI and urgency around AI including business impact related to financial services use cases

  • Practical implementation frameworks and resources

Transform how your organization operates with Claude