On demand

Opus 5.5 for Work

Claude Opus 5.5 is now available, and it’s our most capable Opus model for everyday work. It communicates more naturally and it costs about 40% less than Opus 5 on typical workloads billed by token, including usage credits.

Join Anthropic's team for a look at what's changed and how to use Opus 5.5 for your work. We'll show you practical use cases you can start with today, and the model improvements in writing, analysis, and collaboration. We’ll leave time for Q&A at the end.

Featured speakers

  • Amelia Pedone

    Customer Success @ Anthropic

  • Nathan Wu

    Applied AI @ Anthropic

  • Nicholas Lin

    Head of Product for Financial Services @ Anthropic

What you’ll learn

  • Improvements of Opus 5.5 over Opus 5.0, and how you can use it as your daily driver

  • How you can set ambitious goals with Claude

  • Work through a real project with Opus 5.5, from data analysis, to writing a doc with a teammate, to presenting it in slide format

Transform how your organization operates with Claude