On demand

Long Running Agents: How Outtake built a cyber investigator on Claude

AI is making it cheaper and faster for bad actors to operate online. In response, Outtake built a fleet of cyber agents to fight back by identifying and dismantling threat networks across fake executive profiles, cloned websites, and fraudulent apps. In this webinar, they’ll walk through their Recon Agent, built on Claude, which traces a single threat indicator to the full adversarial network behind it in minutes. Join us for a live demo and practical takeaways for builders creating long-running agents and defenders reimagining security workflows.

Featured speakers

  • Alex Dhillon

    CEO and Founder @ Outtake

  • Jacob Richards

    GTM Team @ Anthropic

  • Justin Young

    Applied AI @ Anthropic

  • Jack Hayford

    Experimental Engineer @ Outtake

What you’ll learn

  • How Outtake uses Claude to autonomously investigate and map threat infrastructure at scale

  • Practical patterns for building long-running agents that handle complex, multi-step workflows

  • Lessons learned from shipping agentic security workflows in production

Transform how your organization operates with Claude