On demand

Production-Grade Agents on Claude Sonnet 5: Live with Zed and ClickHouse

Join Neel at Zed, and Ryadh at ClickHouse, alongside Musa, a member of Anthropic's Technical Staff, for an inside look at how they're running real agentic workloads on Claude Sonnet 5 — in production, at scale.

Sonnet 5 brings top-tier intelligence to long-running, high-volume agent work, with a price-to-performance ratio that lets you run it across an entire product rather than reserving it for the hardest calls. In this session, both teams share how they put that to work: what Sonnet 5 unlocked, the design decisions that mattered, and where it changed what they could ship. Expect live demos in their own products, honest reflections on what worked and what didn't, and takeaways you can apply immediately.

Whether you're choosing between models or already building agents at scale, this session shows what frontier capability looks like when it's fast and efficient enough to put everywhere.

Featured speakers

  • Musa Mohannad

    Applied AI @ Anthropic

  • Ryadh Dahimene

    AI/ML Product @ Clickhouse

  • Neel Chotai

    Backend Engineer @ Zed

What you’ll learn

  • Two live product demos: See how Zed and ClickHouse run Sonnet 5 inside their products on real workflows — and the results they're getting

  • Intelligence that scales: Hear how each team uses Sonnet 5 for sustained, high-volume agent work, and the design decisions that made it hold up in production

  • Q&A with practitioners: Ask two builders and an Anthropic team member who work with Sonnet 5 every day

Transform how your organization operates with Claude