On demand

Claude on Google Cloud: Monitoring and Securing Agents at Scale

Autonomous agents can now take actions across systems, make decisions without manual human review, and operate at scale. That creates real questions for security and IT teams: how do you enforce what an agent is allowed to do, and how do you trace and audit what it actually did. Join Anthropic and Google Cloud for a technical session on answering both in production — building Claude agents with Claude Agent SDK, applying guardrails at every tool call, and sending traces and audit events into Google Cloud Observability.

Pre-recorded event: This is a rebroadcast of our June 24 session. Anthropic team members will be in the chat live to answer your questions.

Featured speakers

  • Roy Arsan

    Applied AI, Anthropic

  • Ivan Nardini

    Developer Relations Engineer (AI/ML) at Google Cloud

What you’ll learn

  • How to give each agent a scoped identity and enforce per-agent and per-user policies with Agent Identity, Cloud IAM, and Agent Gateway

  • How Model Armor is designed to detect and block prompt injection, tool poisoning, and data leakage at runtime

  • How Anthropic's Agent SDK emits OpenTelemetry traces and audit events into Cloud Observability, and how its hooks and permission layers let you enforce policy on every tool call

Transform how your organization operates with Claude