Multiple dates

Building your first workflow with Cowork

Join Anthropic's Customer Success Team for a step-by-step guide to launching your first workflow with Cowork. Ideal for brand new users, this session will give you an overview of what Cowork is, how to get started, and how to get the most value out of it as your agentic partner. In 45 minutes, we'll walk you through a live build-along — building a personal weekly digest from scratch — followed by Q&A, so you walk away with practical next steps for using Claude as part of your daily workflow.

This session will be most valuable if you come with connectors ready to connect!

Featured speakers

  • Amelia Pedone

    Customer Success @ Anthropic

  • Shannon McNeil

    Customer Success @ Anthropic

What you’ll learn

  • Cowork basics - connectors, skills, and plugins explained simply, and when to use Cowork vs. Chat.

  • Building your weekly digest - a live, hands-on build of a personal digest that pulls together your priorities, calendar, and updates for the week.

  • Permissions, demystified - what Cowork is asking for when it requests a permission, and what to look for before approving.

  • Making it stick - turning your digest into a scheduled task so it runs automatically every week, plus where to find what's enabled for your org.

Transform how your organization operates with Claude