Multiple dates

Virtual Claude Code Workshop

Multiple sessions available. Choose your preferred date and time on the form.

This Claude Code workshop, presented with Tenex, is a 1.5 hour product experience for engineers who ship in codebases they did not write — platform, product, infrastructure, and the teams that own what runs in production.The focus is the product, the people who build it, and the work you do every sprint.

What you’ll learn

  • See Claude Code on a real codebase, not a to-do app. A fintech merchant console you have never seen, a real ticket, and a change planned before a line gets written — shown as one continuous workday, not a feature tour.

  • Take a ticket to a pull request in 90 minutes. Hands-on from the first minute: clone, trace the code, build the feature, open the PR. Anthropic and Tenex engineers on the call to unblock you.

  • Leave with tooling, not a pile of notes. You walk out with a CLAUDE.md and a skill you wrote yourself, checked into git — ready to drop into your own repo Monday morning.

Transform how your organization operates with Claude