Multiple dates

Virtual Claude Workshop

Multiple sessions available. Choose your preferred date and time on the form.

This Claude Workshop, presented with Tenex, is a 1.5 hour product experience for business leaders who live in documents, spreadsheets, decks, and cross-tool workflows — Finance, Operations, Marketing, HR, Legal, Sales. The focus is the product, the people who build it, and the work you do every week.

What you’ll learn

  • See Claude handle a real workday, not a demo sandbox. A live "Day in the Life" that follows a business leader through one continuous morning: the brief pulled from Slack and Salesforce, the variance analysis the CFO needed by noon, the board deck that built itself, the internal tool Engineering said they couldn't get to this quarter.

  • Build something real for your role in 45 minutes. Hands-on from the first minute with Claude, Claude for Excel and PowerPoint, and connectors across Google Workspace, Salesforce, Slack, and Jira. Anthropic and Tenex teams on the call to unblock you.

  • Leave with a plan, not a pile of notes. You walk out with a personalized "Your First Week with Claude" guide already saved — ready to open Monday morning.

Transform how your organization operates with Claude