On demand

Scaling AI Agent Development at Netflix: Production Insights with Claude Sonnet 4.5

Join Netflix engineering leaders and Anthropic's Applied AI team for an exclusive deep dive into how Netflix scales AI-powered productivity across 3,000+ developers. Learn how Netflix's internal AI infrastructure strategy delivers quality context through centralized infrastructure, configuration management, and rigorous evaluation frameworks. This technical session goes beyond theory to show real implementations, architectural decisions, and demonstrated productivity improvements powered by Claude Sonnet 4.5 from one of the world's most sophisticated engineering organizations.

Featured speakers

  • Matt Bleifer

    Product Manager @ Anthropic

  • Gagan Bhat

    Applied AI @ Anthropic

  • Eric Wendelin

    Engineering Leader @ Netflix

  • Adam Berry

    Staff Engineer @ Netflix

  • Zee Waheed

    AI Platform Team @ Netflix

What you’ll learn

  • Netflix's AI infrastructure strategy - How Netflix prioritizes and scales internal AI capabilities across a 3,000+ developer organization

  • Evaluation frameworks that work - How Netflix measures model performance, developer productivity, and drives continuous improvement

  • Claude Sonnet 4.5 capabilities - Latest model features enabling unprecedented reliability and performance

  • Developer experience transformation - Moving beyond operational assistant bots

Transform how your organization operates with Claude