On demand

Scaling Claude with Cost Controls

Join Anthropic for a practical session on Claude Enterprise cost controls. In 45 minutes, we'll make consumption-pricing spend predictable with a lightweight setup one admin can turn on the same day: model defaults, per-teammate spend visibility, natural language cost answers from Analytics Chat, and usage and cost reporting through the Analytics API. We'll demo important settings throughout and speak to how to best think about deploying Claude across your organization.

Featured speakers

  • Mark Dominguez

    Customer Success @ Anthropic

What you’ll learn

  • Set up in 15 minutes — model defaults & entitlements, per-teammate spend visibility, and plain-English cost answers from Analytics Chat

  • Spend without surprises — the three commitments for keeping consumption pricing predictable with one admin and no finops function.

  • Catch the newest features — what just shipped for cost management and what's coming next, straight from the product team.

Transform how your organization operates with Claude