On demand

Scaling development with remote agents: Best practices and deep dive with Augment Code

Join Augment Code and Anthropic for an exclusive technical deep dive into how remote agents are transforming software development. Learn how to evolve from individual contributor to supervisor of AI engineering teams, managing dozens of agents running in the cloud. This workshop goes beyond theory to show actual implementation, prompts, and infrastructure powering end-to-end task completion. Discover how Claude 4 enables unprecedented agent reliability and see live demonstrations of the new developer experience where you supervise rather than code directly.

Featured speakers

  • Cal Rueb

    Member of Technical Staff at Anthropic

  • Lior Neumann

    Member of Technical Staff, Augment Code

What you’ll learn

  • Mastering the supervisor experience - best practices for managing 10+ AI agents simultaneously

  • Technical architecture insights - behind the scenes look at infrastructure and technical challenges of building remote agents at scale

  • Practical implementation guidance - See actual prompts, techniques, and workflows that work in production environments, not toy examples

  • Economic unlock strategies - learn parallel agent execution and the business impact of remote agent adoption

Transform how your organization operates with Claude

Scaling development with remote agents: Best practices and deep dive with Augment Code | Claude by Anthropic