Dec 22, 2026 — 10:00 – 11:00 AM PT

Scheduled tasks: hand Claude the work you repeat every week

Join Anthropic and our partner Andela for a 60-minute live session on having Claude run your recurring work on a schedule. Weekly updates get skipped and urgent emails get missed when they depend on someone remembering. You’ll see how scheduled tasks handle that work while you’re away, watch tasks built live, and leave knowing how to write your first one. Live Q&A follows.

Featured speakers

  • Cory Hymel

    Head of Research, Andela

  • Ethan Abrams

    Customer Success, Anthropic

What you’ll learn

  • How scheduled tasks work. What happens each time a task runs, and why everything it needs belongs in your instructions.

  • What’s worth scheduling. Four quick questions that tell you which work to hand off and which to keep in a chat.

  • How to write a task that runs well without you. Five habits, including asking for drafts, reporting on quiet days and keeping track of what’s done.

  • What it looks like on real work. Live demos of a weekly digest, an inbox watch that flags urgent requests and a morning brief that learns from your replies. All demo data is fictional.

  • What to take home. Ready-made prompts and a one-week challenge to schedule your first task.

Transform how your organization operates with Claude