On demand

Secure the Advantage: A CISO’s Guide to Agentic AI

CISOs are being asked to approve agentic AI use cases that didn't exist six months ago, often without a governance playbook, a risk model, or a peer benchmark to work from.

Jason Clinton, Deputy CISO at Anthropic, will break down how he evaluates the capability-versus-risk tradeoff at the center of every one of these decisions: which agentic capabilities are ready for enterprise deployment, which ones aren't, and what controls actually matter when the system you're governing can take actions on its own.

He'll use Claude Cowork, as one example of how governance primitives (scoped access, network egress controls, SIEM-routed telemetry, admin-paced rollout) can ship alongside the capabilities themselves. But the session goes beyond any single product. It's a working framework for how security leaders should be thinking about agent governance right now, with live Q&A throughout.

Featured speakers

  • Jason Clinton

    Deputy CISO @ Anthropic

What you’ll learn

  • A mental model for evaluating agentic use cases. How to break down a request into specific actions, scopes, and blast radii you can actually reason about, rather than treating it as a binary "AI yes or no" decision.

  • The governance primitives that matter. Scoped permissions, egress control, telemetry routing, admin-paced rollout: what good looks like in practice, and the questions to ask your vendors.

  • Where your peers are landing. What CISOs already deploying agentic AI at enterprise scale are prioritizing, and the patterns that separate thoughtful rollouts from the ones generating incidents.

Transform how your organization operates with Claude