On demand

Securing & Governing Claude: The Compliance API and Security Integrations

Join Anthropic’s Product team to learn about recent launches to help you secure and govern Claude across your organization. In 30 minutes, we’ll show how the Claude Compliance API gives Primary Owners programmatic access to their organization’s usage data — activity events, chats, files, and projects — and how Claude plugs into the security stack your team already runs. Built for Enterprise plan admins and security, compliance, and governance teams, with a preview of what’s coming and time for Q&A.

Featured speakers

  • Dor Fledel

    Product @ Anthropic

  • Mark Dominguez

    Customer Success @ Anthropic

  • Ally Mueller

    GTM, Anthropic

What you’ll learn

  • Compliance API essentials — what the API exposes and how Primary Owners turn it on.

  • Fitting Claude into your security stack — how conversation content and activity events flow into the tools your team already runs, across Claude Enterprise and Claude Platform.

  • Future evolutions of our Compliance API — what we’re building toward to deepen programmatic access to usage data

Transform how your organization operates with Claude

Securing & governing Claude: The Compliance API and security integrations | Claude by Anthropic