On demand

Ship Code Faster with Claude Code on Vertex AI

Explore how to build and access Claude Code on Vertex AI to accelerate your development workflows. In this technical webinar, we'll walk through Claude Code's capabilities and how to set it up on Vertex AI. Through live demonstrations, you'll see how Claude Code handles real coding tasks end to end so you can start building with confidence on Vertex AI. We’ll also answer some of the top developer community questions for building with Claude on Vertex AI.

Featured speakers

  • Ivan Nardini

    Developer Relations Engineer (AI/ML) at Google Cloud

  • Roy Arsan

    Applied AI, Anthropic

What you’ll learn

  • Understand Claude Code's core capabilities and how they map to real development workflows

  • Get clarity on feature availability between Claude Code and Vertex AI, so you can make architecture decisions without ambiguity

  • Get up and running with Claude Code on Vertex AI, including how OAuth and API key authentication methods differ, how environment variables behave across sessions, and how to avoid silent auth conflicts

  • Apply best practices for building with Claude Code on Google Cloud

Transform how your organization operates with Claude