On demand

Ship Code Faster with Claude Code on Vertex AI

Explore how to build and access Claude Code on Vertex AI to accelerate your development workflows. In this technical webinar, we'll walk through Claude Code's capabilities and how to set it up on Vertex AI. Through live demonstrations, you'll see how Claude Code handles real coding tasks end to end so you can start building with confidence on Vertex AI. We’ll also answer some of the top developer community questions for building with Claude on Vertex AI.

Pre-recorded event: This is a rebroadcast of our April 2 session. Anthropic team members will be in the chat live to answer your questions.

Featured speakers

  • Ivan Nardini

    Developer Relations Engineer (AI/ML) at Google Cloud

  • Roy Arsan

    Applied AI, Anthropic

What you’ll learn

  • Understand Claude Code's core capabilities and how they map to real development workflows

  • Get clarity on feature availability between Claude Code and Vertex AI, so you can make architecture decisions without ambiguity

  • Get up and running with Claude Code on Vertex AI, including how OAuth and API key authentication methods differ, how environment variables behave across sessions, and how to avoid silent auth conflicts

  • Apply best practices for building with Claude Code on Google Cloud

Transform how your organization operates with Claude