On demand

How to ship and scale agents with Claude Managed Agents

Build and ship a working incident-investigator agent on Anthropic's Managed Agents platform: define an Agent, Environment, and Session, stream events, and wire up custom tools, all in six functions. You'll leave with a running agent, the mental model for the server-side loop, and a roadmap to production features.

Following the build, Eric Liu, Product Manager at Notion, will demo how Notion used Manage Agents to build External Agents, pairing Claude’s coding and file-editing strengths with Notion as the place where your teams collaborate.

Prerequisites

This is a hands-on workshop where you'll be building an agent live on your own laptop. To prepare for the session, take the following steps:

  • Clone the workshop repository: cwc26.short.gy/workshops
  • Run cd cwc-workshops/ship-your-first-managed-agent to enter this session's repo
  • Have your Anthropic API key ready

Featured speakers

  • Isabella He

    Applied AI @ Anthropic

  • Eric Liu

    Product Manager @ Notion

What you’ll learn

  • How to build and ship a production-grade agent with Managed Agents’ three core resources agent, environment, and session

Transform how your organization operates with Claude