On demand

Startup Builds: Getting Started with Loops

Join Mark Nowicki from Anthropic’s Applied AI team for a live session on the four loop patterns in Claude Code, and which one to reach for based on the job in front of you. We’ll run through the four different types of loops to see how each works and what to use each for.

You’ll learn how to build a working loop live: define what done means, set a budget, add a checkpoint, and fix a loop that won’t stop. You’ll leave with runnable loop recipes you can rerun on your own codebase the next day.

Featured speakers

  • Mark Nowicki

    Applied AI @ Anthropic

What you’ll learn

  • The four loop patterns in Claude Code, and which one to reach for based on the job in front of you

  • How to build a loop that finishes: define done, set a budget, add a checkpoint

  • How to fix a loop that won’t stop: and take home recipes you can rerun on your own codebase

Transform how your organization operates with Claude

Startup Builds: Getting started with loops | Claude by Anthropic