Nov 5, 2026 — 9:00 – 9:30 AM PT

The State of Cybersecurity: What Frontier AI Changes for Security Leaders

A briefing for CISOs and security leaders on what attackers can do with AI now, and how to adjust your security program to keep up.

Attackers now use AI to find and exploit software vulnerabilities, and security teams are under pressure to find and fix them sooner. That changes how security programs set priorities and measure their teams. In this session, speakers from Anthropic walk through what our published threat research shows about how attackers use AI, and what security leaders are changing in their programs as a result. You’ll also see how teams use Claude Security to scan their codebases and review suggested patches, so you can start fixing vulnerabilities right away.

Featured speakers

  • Riggs Goodman

    Applied AI @ Anthropic

  • Brett Andrews

    Applied AI, Anthropic

What you’ll learn

  • How attackers are using AI today, based on Anthropic’s published threat research

  • How to update your security program for faster attacks, including SLAs and incentives that encourage teams to scan for vulnerabilities

  • Practical first steps for managing vulnerabilities with Claude, from scanning code to reviewing suggested patches

Transform how your organization operates with Claude