Oct 21, 2026 — 10:00 – 11:00 AM PT

Tokenomics on AWS: Control and optimize your Claude spend

The price per token is only part of what you pay to run Claude on AWS. The rest depends on how you set it up. Your default models, your admin controls, and the way your agents are built all shape the final bill. You control every one of them, and this session shows you how to optimize the cost of Claude on AWS.

In this technical session, Anthropic and AWS will walk through two before-and-after cost comparisons. The first covers admin setup, spend controls, and default model settings for Claude Code, Claude Enterprise, and Claude Desktop on Amazon Bedrock. The second shows builders on the Claude API how to measure cost per completed task for an existing agent, then use Claude Code to find savings and measure again.

What you’ll learn

  • How to optimize cost of Claude on AWS

  • How to set up admin and spend controls for Claude Code, Claude Enterprise, and Claude Desktop on Amazon Bedrock.

  • How to choose default models and settings that keep cost in check.

  • How to measure cost per completed task for an agentic application.

  • How to use Claude Code to find and apply savings in your API application, then compare the results.

Transform how your organization operates with Claude