On demand

Unified Claude: Security and admins Q&A session

We invite admins and security teams to join Anthropic’s team for guidance on how to migrate your org to unified Claude before the deprecation of the separate chat and Cowork experience. Leave knowing why one unified Claude is simpler for your team and easier for you to govern, and exactly how to make the switch.

Featured speakers

  • Amelia Pedone

    Customer Success @ Anthropic

  • Abel Ribbink

    Applied AI, Security, Anthropic

What you’ll learn

  • How unified claude simplifies the governance experience for admins

  • Why unified Claude makes it easier for end users to use Claude for work

  • How to run a security review for the unified Claude experience

  • The rollout timeline, and what you can do now to prepare

Transform how your organization operates with Claude