On demand

Unified Claude: What it means for admins

Chat and Cowork are coming together into a single, simpler Claude experience across web, desktop, and mobile: one place for everything from asking a quick question to producing a deliverable with a full analysis.

We invite admins and security teams to join Anthropic’s team for a look at what’s changing for your organization, and when. Leave knowing why one unified Claude is simpler for your team and easier for you to govern, and exactly how to make the switch. We’ll leave time for Q&A at the end.

Featured speakers

  • Dor Fledel

    Product @ Anthropic

  • Mayank Malhotra

    Product @ Anthropic

  • Amelia Pedone

    Customer Success @ Anthropic

What you’ll learn

  • How unified Claude simplifies the governance experience for admins

  • Why unified Claude makes it easier for end users to use Claude for work

  • How to run a security review for the unified Claude experience

  • The rollout timeline, and what you can do now to prepare

Transform how your organization operates with Claude