On demand

Voice and Intelligence: Building the Human Interface for Customer Experience

Scripted phone systems only handle what the script anticipated. Most callers want something it didn't. Voice agents that reason can still handle it anyway.

Join Nikhil Gupta, CTO and Co-Founder from Vapi, and Marius Buleandra on the Applied AI Team at Anthropic for a conversation on what happens when real-time voice meets frontier intelligence and the new opportunities it opens for every customer conversation. Built on the platform behind 1 billion+ calls and 1M+ developers.

Featured speakers

  • Marius Buleandra

    Applied AI Team @ Anthropic and Former YC Founder

  • Nikhil Gupta

    Founder & CTO @ Vapi

What you’ll learn

  • Why voice is the highest-intent channel, and why CSAT hasn't moved in a decade

  • How real-time voice infrastructure and frontier LLMs like Claude combine into a genuinely human interface

  • The use cases Vapi and Claude are uniquely suited for, from inbound support to outbound qualification and complex multi-step tasks

  • Where voice AI goes next, and how to position your team for it

Transform how your organization operates with Claude