On demand

What We Shipped: Feature Updates, Tips, and Live Q&A with the Claude Code Team

Join the team for a monthly look at what we’ve shipped and how to get the most out of Claude Code. We’ll walk through the latest features, share tips from our own workflows, and answer your questions live.

Featured speakers

  • Adam Wolff

    Claude Code @ Anthropic

  • Thariq Shihpar

    Claude Code @ Anthropic

  • Kacie Jenkins

    Claude Code Marketing @ Anthropic

What you’ll learn

  • What shipped recently: we’ll walk through new Claude Code features and improvements, with context on why we built them and how to adopt them

  • Practical tips and tutorials straight from the team: the workflows we actually use day to day

  • Live Q&A: bring your questions and get answers directly from the people building the product

Transform how your organization operates with Claude